Loading

AI Fluency for Scientists (beta)

A structured program that teaches you how to approach your work in an AI-fluent way.

40 lessons3 hrNo completion badge
What you’ll learnBy the end of this course, you’ll be able to
  • Get help analyzing sensitive data without sharing the data
  • Ask for answers you can check, with the code, assumptions and sources shown
  • Hand off a whole workflow, and test whether you can trust the result

Each lesson takes 2 to 7 minutes, and most of them are hands-on exercises in Claude.

What you will build

  • A workspace where Claude already knows your research, so you stop explaining it
  • An agent that finds the new papers in your field and reports to you every week
  • A five-task benchmark that shows whether a new model is better at your work

Who this course is for

Working scientists in the life sciences: bench, computational or clinical. No AI experience needed.

Lay the groundwork

Before you give an AI your work, develop a plan for how you will collaborate with it and what data you feel comfortable sharing with it. By the end of this section you will have an understanding of different approaches for collaborating with AI, and rules for what you want to share.

Give AI the context and goals it needs

AIs tend to give generic answers unless they have context about your work. This section shows you what an AI needs to know to be helpful, and how to make that context persist between sessions. By the end of this section you will have an AI that already knows your research, your methods and your goals, plus five experiments to try with it.

  • 9

    Change how you ask questions to get answers you can validate

    5 min

    In this module you will learn how to ask a question so that you can validate the AI’s answer.

    When you ask an AI a question, it returns an answer based on statistical probabilities. This is very powerful: the AI has to understand a lot to answer any question at all. But it has limits, too.

    For example, if you ask it to pick a random number between 1 and 10, it often picks 7. Why? Let's look at a random distribution compared to the distribution of how humans would answer that question.

    Why 7?

    Each chart shows how often each number comes up when you ask, “Pick a random number between 1 and 10.”

    Three bar charts of the numbers 1 to 10. A random number generator picks each about 10% of the time. People pick 7 about 28% of the time, more than any other number. An AI picks 7 most of the time.

    With a random number generator, every number is equally likely. People have favorites, and 7 is the most common. AI learned from what people wrote, and it gives the most likely answer.

    The 28% is from Kubovy and Psotka (1976), who asked 558 people for the first digit that came to mind. The other bars for people and for the AI are drawn to show the idea, not measured.

    Try it in Claude

    1. Go ahead and try it. Open claude.ai and paste this prompt. Try it as many times as you like, in a new chat each time. How often do you get the number 7?

    In a new chat:

    Pick a random number between 1 and 10.

    1. Now try this.

    In another new chat:

    Make a small random number generator and use it to pick a random number between 1 and 10.

    If you ask the question this way, you will actually get a random number. Claude is no longer predicting the likeliest answer. It writes a short program, runs it, and reports the result.

    So the way you ask a question changes how the AI arrives at its answer. This is important when you want to validate an answer, because you can ask for it in a form that shows the underlying assumptions the AI is making.

    1. Try that on a question that matters to you. Go back to your course chat, where Claude gave you five experiments.

    In your course chat:

    Of the experiments we brainstormed, which is the best to start with?

    1. Like the 7, that pick is the likeliest answer, and it rests on assumptions you can’t see yet. Now ask for a model that you can check and edit.

    In the same chat:

    Build me a prioritization model for my five experiments that I can edit. List the assumptions you are making. Let me change any assumption to see how the ranking changes.

    1. Change one assumption that is wrong for you. See whether a different experiment comes out on top.

    Key takeaway

    The way you ask a question changes how the AI arrives at its answer. When an answer matters, ask in a way that lets you validate how it got there.

    Go deeper

    • Coming soon: How can you tell what an AI is thinking? Shows why an AI’s own account of its reasoning can be wrong, what researchers see when they look inside the model, and when to check the source yourself.
    • Coming soon: How does an AI learn right from wrong? Explains how Claude’s character is shaped: learning from text, a written constitution, and feedback in training.
    Done

Build good habits for working with AI

How you work with an AI affects the result as much as what you ask for. These habits apply to any task and any AI tool, and they keep you in control of your work and your decisions. By the end of this section you will have seven habits that get you better results from any AI tool, while the thinking and the decisions stay yours.

Learn to work agentically

In a chat, you direct every step, so the AI saves you time only while you are there. This section shows you how to hand over a whole workflow, and how to know whether you can trust the result. By the end of this section you will have a tested skill that does part of your work the way you would, and an agent that reports on your field every week.

Find the edge of Claude's evolving capabilities

AI capabilities are advancing rapidly. To be truly AI literate, you'll need to stay adaptive, keep an experimental mindset, and learn to think bigger about what's possible. By the end of this section you will have a first-hand sense of how far AI can go today, and a more ambitious version of one of your own ideas.

Set benchmarks for the progress that matters to you

New models come out often, and their public scores say little about your own work. This section gives you a repeatable way to measure whether AI is getting better at the tasks you care about, and to decide in advance what you will do when it is. By the end of this section you will have your own benchmark, so when a new model comes out you can tell in minutes whether it is better at your work.