Loading

AI Fluency for Scientists (beta)

A structured program that teaches you how to approach your work in an AI-fluent way.

40 lessons3 hrNo completion badge
What you’ll learnBy the end of this course, you’ll be able to
  • Get help analyzing sensitive data without sharing the data
  • Ask for answers you can check, with the code, assumptions and sources shown
  • Hand off a whole workflow, and test whether you can trust the result

Each lesson takes 2 to 7 minutes, and most of them are hands-on exercises in Claude.

What you will build

  • A workspace where Claude already knows your research, so you stop explaining it
  • An agent that finds the new papers in your field and reports to you every week
  • A five-task benchmark that shows whether a new model is better at your work

Who this course is for

Working scientists in the life sciences: bench, computational or clinical. No AI experience needed.

Lay the groundwork

Before you give an AI your work, develop a plan for how you will collaborate with it and what data you feel comfortable sharing with it. By the end of this section you will have an understanding of different approaches for collaborating with AI, and rules for what you want to share.

Give AI the context and goals it needs

AIs tend to give generic answers unless they have context about your work. This section shows you what an AI needs to know to be helpful, and how to make that context persist between sessions. By the end of this section you will have an AI that already knows your research, your methods and your goals, plus five experiments to try with it.

Build good habits for working with AI

How you work with an AI affects the result as much as what you ask for. These habits apply to any task and any AI tool, and they keep you in control of your work and your decisions. By the end of this section you will have seven habits that get you better results from any AI tool, while the thinking and the decisions stay yours.

  • 16

    Break a workflow down into steps

    5 min

    When you’re getting started with AI, it’s better to focus on small, well-defined steps, then build up to more ambitious goals as you develop your skills. It is also easier to quality-check a single step than a long and complex workflow.

    In this module, you will break a workflow down into steps. Each step has inputs, a process and outputs.

    One job, pulled apart

    Here is a job, as you would say it out loud: “Turn this week’s measurements of how the cells responded to the drug into one slide for lab meeting.”

    Said out loud, it sounds like one job. Nothing in the sentence says what to do first, or how you would know it went right. Pulled apart, it is four steps:

    StepInputProcessOutput
    1. Clean the dataRaw measurementsBackground readings are subtracted, and samples that failed are removed.Clean table, removed samples
    2. Run the statisticsClean tableEach dose of the drug is compared with the untreated cells.Test results
    3. Make the figureClean table, test resultsThe data are plotted and the significant differences are marked.Figure
    4. Draft the slideFigure, test results, removed samplesA title, the figure and three lines of text are put together.Draft slide

    Each step does one thing, and each can be checked on its own. The output of one step is exactly the input a later step needs. The list of removed samples goes to step 4, so the lab can see what was left out. The last output is a draft. You read it before anyone else sees it.

    Try it in Claude

    In this exercise you will break one of your own workflows down into steps. Then you will ask Claude to break down the same workflow, and compare the two.

    First, on your own

    Pick a workflow you repeat. Choose one of these, or write your own.

    Now list its steps.

    1. Go to your course chat. We are going to break down the workflow again. This time, Claude will help us, to see if we land somewhere different.

    Here is a workflow I repeat: [your workflow]

    Ask me up to five questions about how I do it. Then break it down into steps. Be extremely specific and granular in your steps. Answer in a table: the step, its inputs, its process, its outputs, and how I would check that the step went right.

    1. Answer Claude’s questions, then compare its list with yours.
    1. When the table is right, save it.

    In the same chat:

    Save the table in my folder as a file called “workflow steps.”

    Key takeaway

    When you ask AI for help with something and it fails, break the job down into steps to troubleshoot where something went wrong. For each step, name its inputs, its process, its outputs and how you would check it. Then work on one step at a time.

    Done

Learn to work agentically

In a chat, you direct every step, so the AI saves you time only while you are there. This section shows you how to hand over a whole workflow, and how to know whether you can trust the result. By the end of this section you will have a tested skill that does part of your work the way you would, and an agent that reports on your field every week.

Find the edge of Claude's evolving capabilities

AI capabilities are advancing rapidly. To be truly AI literate, you'll need to stay adaptive, keep an experimental mindset, and learn to think bigger about what's possible. By the end of this section you will have a first-hand sense of how far AI can go today, and a more ambitious version of one of your own ideas.

Set benchmarks for the progress that matters to you

New models come out often, and their public scores say little about your own work. This section gives you a repeatable way to measure whether AI is getting better at the tasks you care about, and to decide in advance what you will do when it is. By the end of this section you will have your own benchmark, so when a new model comes out you can tell in minutes whether it is better at your work.