Loading

AI Fluency for Scientists (beta)

A structured program that teaches you how to approach your work in an AI-fluent way.

40 lessons3 hrNo completion badge
What you’ll learnBy the end of this course, you’ll be able to
  • Get help analyzing sensitive data without sharing the data
  • Ask for answers you can check, with the code, assumptions and sources shown
  • Hand off a whole workflow, and test whether you can trust the result

Each lesson takes 2 to 7 minutes, and most of them are hands-on exercises in Claude.

What you will build

  • A workspace where Claude already knows your research, so you stop explaining it
  • An agent that finds the new papers in your field and reports to you every week
  • A five-task benchmark that shows whether a new model is better at your work

Who this course is for

Working scientists in the life sciences: bench, computational or clinical. No AI experience needed.

Lay the groundwork

Before you give an AI your work, develop a plan for how you will collaborate with it and what data you feel comfortable sharing with it. By the end of this section you will have an understanding of different approaches for collaborating with AI, and rules for what you want to share.

Give AI the context and goals it needs

AIs tend to give generic answers unless they have context about your work. This section shows you what an AI needs to know to be helpful, and how to make that context persist between sessions. By the end of this section you will have an AI that already knows your research, your methods and your goals, plus five experiments to try with it.

Build good habits for working with AI

How you work with an AI affects the result as much as what you ask for. These habits apply to any task and any AI tool, and they keep you in control of your work and your decisions. By the end of this section you will have seven habits that get you better results from any AI tool, while the thinking and the decisions stay yours.

Learn to work agentically

In a chat, you direct every step, so the AI saves you time only while you are there. This section shows you how to hand over a whole workflow, and how to know whether you can trust the result. By the end of this section you will have a tested skill that does part of your work the way you would, and an agent that reports on your field every week.

Find the edge of Claude's evolving capabilities

AI capabilities are advancing rapidly. To be truly AI literate, you'll need to stay adaptive, keep an experimental mindset, and learn to think bigger about what's possible. By the end of this section you will have a first-hand sense of how far AI can go today, and a more ambitious version of one of your own ideas.

Set benchmarks for the progress that matters to you

New models come out often, and their public scores say little about your own work. This section gives you a repeatable way to measure whether AI is getting better at the tasks you care about, and to decide in advance what you will do when it is. By the end of this section you will have your own benchmark, so when a new model comes out you can tell in minutes whether it is better at your work.

  • 37

    Build a small benchmark from your own work

    7 min

    Public benchmarks say little about your own work. A small benchmark of your own lets you measure whether AI is getting better at the things you care about.

    In this exercise Claude will draft a five-item benchmark for your work, you will improve it, and you will save it so that you can run it at any time.

    Try it in Claude

    Each item has two parts: an input, and what good looks like. The input is the actual material that Claude works on, such as a paragraph from a draft, written out in full. It has to be exactly the same every time you run the benchmark, or you can’t compare the results.

    1. Go to your course chat. Ask Claude for a first draft.

    Based on what you know about my work, draft a five-item benchmark that would show whether AI is getting better at the things I care about. Make at least two items hard enough that you would probably fail them today.

    For each item, write out a short made-up input in full, as text, and say what a passing answer looks like. Don't just describe the input, and don't rely on any file from me.

    1. Give Claude feedback. Imagine that someone you work with proposed these items. Which ones don’t matter? Which are too easy? Where is “what good looks like” wrong? Tell Claude, and see what it changes.

    2. Replace the made-up inputs with real ones. This is optional. Real material from your own work makes the results mean more. Use only what your sharing rules allow, because it will be saved in the skill. You can replace one input or all five.

    In the same chat:

    Replace the input for item [the item number] with this real one, and update what a passing answer looks like:

    [your real input, pasted as text]
    1. Save the benchmark as a skill. You can then run it in any chat by typing “run my benchmark.”

    In the same chat:

    Save this as a skill so that when I say “run my benchmark,” you answer all five items, grade each one, and give me a table of pass or fail with the reason. Put the five inputs and the passing criteria inside the skill, word for word, so that it runs without asking me anything. Then show me the skill.

    1. Check the skill. You should see all five inputs written out in full. If any input is only described, ask Claude to write it out and save the skill again.

    Key takeaway

    Build your benchmark from your own work, keep it small, and include items that Claude can’t do yet. The items Claude fails today are the ones that will show you progress.

    Done