Loading

AI Fluency for Scientists (beta)

A structured program that teaches you how to approach your work in an AI-fluent way.

40 lessons3 hrNo completion badge
What you’ll learnBy the end of this course, you’ll be able to
  • Get help analyzing sensitive data without sharing the data
  • Ask for answers you can check, with the code, assumptions and sources shown
  • Hand off a whole workflow, and test whether you can trust the result

Each lesson takes 2 to 7 minutes, and most of them are hands-on exercises in Claude.

What you will build

  • A workspace where Claude already knows your research, so you stop explaining it
  • An agent that finds the new papers in your field and reports to you every week
  • A five-task benchmark that shows whether a new model is better at your work

Who this course is for

Working scientists in the life sciences: bench, computational or clinical. No AI experience needed.

Lay the groundwork

Before you give an AI your work, develop a plan for how you will collaborate with it and what data you feel comfortable sharing with it. By the end of this section you will have an understanding of different approaches for collaborating with AI, and rules for what you want to share.

  • 3

    Come up with starting use cases for AI

    5 min

    AI can help with almost any part of your work, so it's helpful to think through the ways it can be most useful to you.

    Think first, then try it in Claude

    1. Answer these on your own, before you open Claude. Your answers fill the matching blanks in the prompts, here and in later lessons.

    1. What takes too long

    Think about last week. Which parts of your work do you wish took less time?

    2. What you would do with more time

    What would you do if you had unlimited time? What do you wish you had the time to try?

    3. What stays yours

    Which parts do you want to keep doing yourself rather than delegate to AI? It might be because they need your judgment or because you want to keep your own skills sharp.

    1. Ask Claude to sharpen your answers. Open claude.ai and start a new chat.

    I'm a [your role] and my work focuses on [your research area]. I'm deciding what I want to use AI for. Here are my notes.

    What takes too long: [what takes too long]
    What I would do instead: [what you would do instead]
    What I want to keep doing myself: [what you want to keep]

    Advise me on how AI can best help me in my work. Think ambitiously, and push my thinking forward.

    1. Read Claude’s advice, then sum up your own answer in two lines: what you want AI to help with, and what you will keep. Save them here, and keep a copy in case you sign out or change browsers. You will use them later to choose experiments.

    Your two lines

    What do you want AI to help with, and what will you keep?

    Key takeaway

    Know which work you want AI to help with, and which work you will keep. Write it down, and update it as you learn more.

    Done

Give AI the context and goals it needs

AIs tend to give generic answers unless they have context about your work. This section shows you what an AI needs to know to be helpful, and how to make that context persist between sessions. By the end of this section you will have an AI that already knows your research, your methods and your goals, plus five experiments to try with it.

Build good habits for working with AI

How you work with an AI affects the result as much as what you ask for. These habits apply to any task and any AI tool, and they keep you in control of your work and your decisions. By the end of this section you will have seven habits that get you better results from any AI tool, while the thinking and the decisions stay yours.

Learn to work agentically

In a chat, you direct every step, so the AI saves you time only while you are there. This section shows you how to hand over a whole workflow, and how to know whether you can trust the result. By the end of this section you will have a tested skill that does part of your work the way you would, and an agent that reports on your field every week.

Find the edge of Claude's evolving capabilities

AI capabilities are advancing rapidly. To be truly AI literate, you'll need to stay adaptive, keep an experimental mindset, and learn to think bigger about what's possible. By the end of this section you will have a first-hand sense of how far AI can go today, and a more ambitious version of one of your own ideas.

Set benchmarks for the progress that matters to you

New models come out often, and their public scores say little about your own work. This section gives you a repeatable way to measure whether AI is getting better at the tasks you care about, and to decide in advance what you will do when it is. By the end of this section you will have your own benchmark, so when a new model comes out you can tell in minutes whether it is better at your work.