Loading

AI Fluency for Scientists (beta)

A structured program that teaches you how to approach your work in an AI-fluent way.

40 lessons3 hrNo completion badge
What you’ll learnBy the end of this course, you’ll be able to
  • Get help analyzing sensitive data without sharing the data
  • Ask for answers you can check, with the code, assumptions and sources shown
  • Hand off a whole workflow, and test whether you can trust the result

Each lesson takes 2 to 7 minutes, and most of them are hands-on exercises in Claude.

What you will build

  • A workspace where Claude already knows your research, so you stop explaining it
  • An agent that finds the new papers in your field and reports to you every week
  • A five-task benchmark that shows whether a new model is better at your work

Who this course is for

Working scientists in the life sciences: bench, computational or clinical. No AI experience needed.

Lay the groundwork

Before you give an AI your work, develop a plan for how you will collaborate with it and what data you feel comfortable sharing with it. By the end of this section you will have an understanding of different approaches for collaborating with AI, and rules for what you want to share.

Give AI the context and goals it needs

AIs tend to give generic answers unless they have context about your work. This section shows you what an AI needs to know to be helpful, and how to make that context persist between sessions. By the end of this section you will have an AI that already knows your research, your methods and your goals, plus five experiments to try with it.

Build good habits for working with AI

How you work with an AI affects the result as much as what you ask for. These habits apply to any task and any AI tool, and they keep you in control of your work and your decisions. By the end of this section you will have seven habits that get you better results from any AI tool, while the thinking and the decisions stay yours.

  • 17

    Decide roles for you and the AI

    7 min

    Working with AI doesn’t mean handing over your whole job. For each piece of work, you decide which parts stay with you and which parts the AI does. Making that decision well is called delegation.

    In this module you will look at five ways to divide the work between you and an AI.

    Try it in Claude

    Five roles you can take

    Here is one research workflow, divided between you and an AI in five ways. No role is best. The right one depends on the work, and on where your judgment matters most.

    Your roleWhat you doWhat the AI doesHow it works
    You at the frontFrame the questionSearch the literature, plan the analysis, run the analysis, interpret the results, draft the write-upYou frame the question and decide what matters. The AI helps carry out what follows.
    You in the middleInterpret the resultsFrame the question, search the literature, plan the analysis, run the analysis, draft the write-upYou keep the one step where your judgment matters most, and protect it.
    You at the backReview itThe whole workflowThe AI drafts the work from start to finish. Nothing goes out until it meets the standard you set.
    You running the systemYou watch the results and improve the workflowThe whole workflowFor routine work that repeats. You aren’t in the workflow. You watch how well it performs, and fix the weakest step.
    You calibrating the systemYou review the hardest cases and explain the errorsThe whole workflowThe AI doesn’t know what good looks like on the hard cases. You review those, and explain what it got wrong.

    In every role, you are still accountable for the work.

    We are going to do an exercise illustrating the “You at the front” model. Your goal is to work with Claude to develop a point of view around how you will work differently a year from today. Rather than jumping right into using AI, start by thinking on your own.

    1. Step away from Claude. Close the tab if it helps. Take five minutes with the question below.

    On your own, with no AI

    How might your job change over the next year, if you used AI well? Think about what it could do without being asked each time, what information it could pull in for you, where it could challenge your thinking, and what it could build, model or visualize. Rough notes are fine.

    1. Now go to your course chat. Ask Claude the same question, without showing it your notes.

    Based on what you know about my work, how might my job change over the next year, if I used AI well? Give me five ideas, one line each.

    1. Claude’s five ideas are likely sensible, and likely close to what it would tell anyone in your field. Now give it your notes.

    In the same chat:

    Before I asked you, I wrote down my own answer:

    [how your job might change, in your own words]

    Does this give you any ideas that you didn't have before? How would you build on my ideas to improve them?

    Key takeaway

    Using AI well includes deciding what your own role is. You can lead, review, keep one step for yourself, or run and calibrate the whole system. When the thinking is the point, do your own thinking first and bring in the AI second. You will see things the AI can’t, and you will judge its answer better.

    Done

Learn to work agentically

In a chat, you direct every step, so the AI saves you time only while you are there. This section shows you how to hand over a whole workflow, and how to know whether you can trust the result. By the end of this section you will have a tested skill that does part of your work the way you would, and an agent that reports on your field every week.

Find the edge of Claude's evolving capabilities

AI capabilities are advancing rapidly. To be truly AI literate, you'll need to stay adaptive, keep an experimental mindset, and learn to think bigger about what's possible. By the end of this section you will have a first-hand sense of how far AI can go today, and a more ambitious version of one of your own ideas.

Set benchmarks for the progress that matters to you

New models come out often, and their public scores say little about your own work. This section gives you a repeatable way to measure whether AI is getting better at the tasks you care about, and to decide in advance what you will do when it is. By the end of this section you will have your own benchmark, so when a new model comes out you can tell in minutes whether it is better at your work.