Loading

AI Fluency for Scientists (beta)

A structured program that teaches you how to approach your work in an AI-fluent way.

40 lessons3 hrNo completion badge
What you’ll learnBy the end of this course, you’ll be able to
  • Get help analyzing sensitive data without sharing the data
  • Ask for answers you can check, with the code, assumptions and sources shown
  • Hand off a whole workflow, and test whether you can trust the result

Each lesson takes 2 to 7 minutes, and most of them are hands-on exercises in Claude.

What you will build

  • A workspace where Claude already knows your research, so you stop explaining it
  • An agent that finds the new papers in your field and reports to you every week
  • A five-task benchmark that shows whether a new model is better at your work

Who this course is for

Working scientists in the life sciences: bench, computational or clinical. No AI experience needed.

Lay the groundwork

Before you give an AI your work, develop a plan for how you will collaborate with it and what data you feel comfortable sharing with it. By the end of this section you will have an understanding of different approaches for collaborating with AI, and rules for what you want to share.

  • 5

    Decide what data you can share with AI

    5 min

    Some decisions about sharing data with AI are easy. Many are not. Three questions help you decide:

    • Whose data is it?
    • Could the data identify a person?
    • Does your agreement with this tool cover this data?

    In this exercise you will work through seven cases to develop your own sharing rules.

    Try it in Claude

    Sort seven cases

    Assume that your institution has approved using an AI tool for unpublished research, but not for patient data.

    Drag each card into a bin, or select a card and then its bin.

    • A collaborator’s unpublished data, which they emailed to you
    • A screenshot of an error message, with patient sample IDs in the background
    • Your lab’s own results from a mouse cell line, with no outside agreements
    • Human genomic data that you hold under a controlled-access agreement
    • A table from a rare disease study, with names removed but ages and dates kept
    • A result that your lab may want to patent
    • A script with a password or API key in it
    Share it
      Change it first
        Ask first
          Don’t share it

            7 cards left to sort.

            This is our sort, not a rule. Your institution’s policy and your agreements decide. If you were more cautious than we were, that is fine.

            Have Claude write the analysis, and run it yourself

            1. Open claude.ai and start a new chat. This prompt describes a sample dataset and gives Claude none of it.

            I have a patient dataset that I can't share with you. Each row is one patient. The columns are: age in years, sex, treatment group (A or B), a blood marker at the start, the same marker at 12 weeks, and whether the patient dropped out.

            Make up a stand-in file with 40 rows in this format. Then write code that compares the change in the marker between the two groups, and test it on the stand-in file. Tell me how to run the same code on my real file, on my own computer, outside Claude.

            1. Look at what you got. You should have code that runs, and you shared no data to get it. To use this on your own work, replace the list of columns with yours. Run the code outside Claude, and check errors and results for patient or other restricted data before you paste them back.

            2. Write your own sharing rules.

            In the same chat:

            I'm a [your role] and my work focuses on [your research area]. List the kinds of material I probably handle. For each one, suggest whether to share it with an AI tool, change it first, ask first, or not share it, based on three questions: whose is it, could it identify a person, and does my agreement with the tool cover it?

            Let me correct the list. Then give it to me as a file called “sharing rules” that I can download.

            1. Correct the list, then download the file. Claude doesn’t know your institution’s policy, so mark anything you aren’t sure of as “ask first.” Keep the file where you can find it, because you will give it to Claude later.

            Key takeaway

            Before you share anything with an AI tool, ask whose it is, whether it could identify a person, and whether your agreement with the tool covers it.

            Done

          Give AI the context and goals it needs

          AIs tend to give generic answers unless they have context about your work. This section shows you what an AI needs to know to be helpful, and how to make that context persist between sessions. By the end of this section you will have an AI that already knows your research, your methods and your goals, plus five experiments to try with it.

          Build good habits for working with AI

          How you work with an AI affects the result as much as what you ask for. These habits apply to any task and any AI tool, and they keep you in control of your work and your decisions. By the end of this section you will have seven habits that get you better results from any AI tool, while the thinking and the decisions stay yours.

          Learn to work agentically

          In a chat, you direct every step, so the AI saves you time only while you are there. This section shows you how to hand over a whole workflow, and how to know whether you can trust the result. By the end of this section you will have a tested skill that does part of your work the way you would, and an agent that reports on your field every week.

          Find the edge of Claude's evolving capabilities

          AI capabilities are advancing rapidly. To be truly AI literate, you'll need to stay adaptive, keep an experimental mindset, and learn to think bigger about what's possible. By the end of this section you will have a first-hand sense of how far AI can go today, and a more ambitious version of one of your own ideas.

          Set benchmarks for the progress that matters to you

          New models come out often, and their public scores say little about your own work. This section gives you a repeatable way to measure whether AI is getting better at the tasks you care about, and to decide in advance what you will do when it is. By the end of this section you will have your own benchmark, so when a new model comes out you can tell in minutes whether it is better at your work.