Loading

AI Fluency for Scientists (beta)

A structured program that teaches you how to approach your work in an AI-fluent way.

40 lessons3 hrNo completion badge
What you’ll learnBy the end of this course, you’ll be able to
  • Get help analyzing sensitive data without sharing the data
  • Ask for answers you can check, with the code, assumptions and sources shown
  • Hand off a whole workflow, and test whether you can trust the result

Each lesson takes 2 to 7 minutes, and most of them are hands-on exercises in Claude.

What you will build

  • A workspace where Claude already knows your research, so you stop explaining it
  • An agent that finds the new papers in your field and reports to you every week
  • A five-task benchmark that shows whether a new model is better at your work

Who this course is for

Working scientists in the life sciences: bench, computational or clinical. No AI experience needed.

Lay the groundwork

Before you give an AI your work, develop a plan for how you will collaborate with it and what data you feel comfortable sharing with it. By the end of this section you will have an understanding of different approaches for collaborating with AI, and rules for what you want to share.

Give AI the context and goals it needs

AIs tend to give generic answers unless they have context about your work. This section shows you what an AI needs to know to be helpful, and how to make that context persist between sessions. By the end of this section you will have an AI that already knows your research, your methods and your goals, plus five experiments to try with it.

Build good habits for working with AI

How you work with an AI affects the result as much as what you ask for. These habits apply to any task and any AI tool, and they keep you in control of your work and your decisions. By the end of this section you will have seven habits that get you better results from any AI tool, while the thinking and the decisions stay yours.

Learn to work agentically

In a chat, you direct every step, so the AI saves you time only while you are there. This section shows you how to hand over a whole workflow, and how to know whether you can trust the result. By the end of this section you will have a tested skill that does part of your work the way you would, and an agent that reports on your field every week.

Find the edge of Claude's evolving capabilities

AI capabilities are advancing rapidly. To be truly AI literate, you'll need to stay adaptive, keep an experimental mindset, and learn to think bigger about what's possible. By the end of this section you will have a first-hand sense of how far AI can go today, and a more ambitious version of one of your own ideas.

Set benchmarks for the progress that matters to you

New models come out often, and their public scores say little about your own work. This section gives you a repeatable way to measure whether AI is getting better at the tasks you care about, and to decide in advance what you will do when it is. By the end of this section you will have your own benchmark, so when a new model comes out you can tell in minutes whether it is better at your work.

  • 39

    Decide what each score would change

    3 min

    A benchmark result is only useful if it changes what you do. Decide in advance what a better result would change.

    In this exercise you will write one rule, such as: “When this item passes three runs in a row, I will stop checking every plate and check one in five.” Keep any check that protects patients or that a regulator requires.

    Try it in Claude

    1. Go to your course chat. Ask for some options.

    Run my benchmark, and look at the items you fail. If a future model passed them reliably, what could I do differently in my work? Give me three rules in this form: when this item passes this reliably, I will make this change and keep this check.

    1. Pick the rule that matters most to you, and push back on it. What would go wrong if you acted too early? The more a mistake would cost, the more runs in a row you should ask for. Keep any check that protects patients or that a regulator requires.

    2. Save the rule. Run your benchmark again when the next model comes out.

    In the same chat:

    Add the final rule to my benchmark skill.

    Key takeaway

    Decide in advance what a better result would change. Then, when a new model comes out, rerun your benchmark and let your rule tell you what to do.

    Done