Loading

AI Fluency for Scientists (beta)

A structured program that teaches you how to approach your work in an AI-fluent way.

40 lessons3 hrNo completion badge
What you’ll learnBy the end of this course, you’ll be able to
  • Get help analyzing sensitive data without sharing the data
  • Ask for answers you can check, with the code, assumptions and sources shown
  • Hand off a whole workflow, and test whether you can trust the result

Each lesson takes 2 to 7 minutes, and most of them are hands-on exercises in Claude.

What you will build

  • A workspace where Claude already knows your research, so you stop explaining it
  • An agent that finds the new papers in your field and reports to you every week
  • A five-task benchmark that shows whether a new model is better at your work

Who this course is for

Working scientists in the life sciences: bench, computational or clinical. No AI experience needed.

Lay the groundwork

Before you give an AI your work, develop a plan for how you will collaborate with it and what data you feel comfortable sharing with it. By the end of this section you will have an understanding of different approaches for collaborating with AI, and rules for what you want to share.

Give AI the context and goals it needs

AIs tend to give generic answers unless they have context about your work. This section shows you what an AI needs to know to be helpful, and how to make that context persist between sessions. By the end of this section you will have an AI that already knows your research, your methods and your goals, plus five experiments to try with it.

Build good habits for working with AI

How you work with an AI affects the result as much as what you ask for. These habits apply to any task and any AI tool, and they keep you in control of your work and your decisions. By the end of this section you will have seven habits that get you better results from any AI tool, while the thinking and the decisions stay yours.

Learn to work agentically

In a chat, you direct every step, so the AI saves you time only while you are there. This section shows you how to hand over a whole workflow, and how to know whether you can trust the result. By the end of this section you will have a tested skill that does part of your work the way you would, and an agent that reports on your field every week.

  • 24

    Do the work, then ask for the skill

    5 min

    One way to make a skill is to give Claude instructions upfront. Another approach is to do some work yourself, and then ask Claude to create a skill that outlines the workflow you just went through, so that you don’t have to do it all again the next time. A skill is a set of written instructions that Claude opens when a job matches it.

    In this exercise you will create a skill that edits a paragraph for clarity. You will rewrite a poorly written paragraph yourself, ask Claude to work out the rules you followed, turn those rules into a skill, and test the skill on a second paragraph.

    Try it in Claude

    First, on your own

    Rewrite the paragraph above for clarity.

    1. Go to your course chat and give Claude both versions.

    Here is a poorly written paragraph:

    It has been widely observed by a number of investigators in the field that, with respect to the storage of samples, there are a variety of different factors, including but not limited to temperature, duration and the number of freeze-thaw cycles, which may potentially have an impact on the quality of the RNA that is subsequently extracted, and it was therefore decided that, for the purposes of the present study, an assessment of sample integrity would be performed prior to the utilization of any samples in downstream analyses, in order that samples of insufficient quality could be excluded.

    Here is my better rewrite of it:

    [your rewrite]

    Can you extrapolate the implicit rules I followed when rewriting this paragraph?

    1. Read the rules and decide whether you agree. Tell Claude which rules to change, drop or add.

    2. Ask Claude to make the skill. If Claude can’t save skills for you, ask it for a step-by-step guide.

    In the same chat:

    Make a skill so that when I say “edit for clarity” it follows those rules.

    1. Ask to see the skill. Then give Claude any feedback that would improve it.

    In the same chat:

    Show me a diagram of the skill where I can see the instructions written as markdown.

    1. Start a new chat, so that Claude can’t see your rewrite or the rules and only the skill carries over. Before you send your first message, turn memory off for this chat only, if it’s on. See how in the Help Center. You should see an empty chat.

    In the new chat:

    Here is a poorly written paragraph. Edit it for clarity.

    In terms of the microscope booking situation, it should be noted that there has been a not insignificant increase in the level of demand for the confocal over the course of the last several months, which is due to the fact that a number of new projects have been initiated, and as a consequence of this it is being proposed that a modification be made to the existing booking system whereby the maximum duration of any individual session would be limited to three hours, with the implementation of this change being anticipated to take place at the beginning of next month, subject to the receipt of feedback from users.

    Key takeaway

    When you have done a piece of work well, ask Claude to work out the rules you followed and save them as a skill. Your own work shows Claude things you would not have thought to write down.

    Done

Find the edge of Claude's evolving capabilities

AI capabilities are advancing rapidly. To be truly AI literate, you'll need to stay adaptive, keep an experimental mindset, and learn to think bigger about what's possible. By the end of this section you will have a first-hand sense of how far AI can go today, and a more ambitious version of one of your own ideas.

Set benchmarks for the progress that matters to you

New models come out often, and their public scores say little about your own work. This section gives you a repeatable way to measure whether AI is getting better at the tasks you care about, and to decide in advance what you will do when it is. By the end of this section you will have your own benchmark, so when a new model comes out you can tell in minutes whether it is better at your work.