Loading

AI Fluency for Scientists (beta)

A structured program that teaches you how to approach your work in an AI-fluent way.

40 lessons3 hrNo completion badge
What you’ll learnBy the end of this course, you’ll be able to
  • Get help analyzing sensitive data without sharing the data
  • Ask for answers you can check, with the code, assumptions and sources shown
  • Hand off a whole workflow, and test whether you can trust the result

Each lesson takes 2 to 7 minutes, and most of them are hands-on exercises in Claude.

What you will build

  • A workspace where Claude already knows your research, so you stop explaining it
  • An agent that finds the new papers in your field and reports to you every week
  • A five-task benchmark that shows whether a new model is better at your work

Who this course is for

Working scientists in the life sciences: bench, computational or clinical. No AI experience needed.

Lay the groundwork

Before you give an AI your work, develop a plan for how you will collaborate with it and what data you feel comfortable sharing with it. By the end of this section you will have an understanding of different approaches for collaborating with AI, and rules for what you want to share.

Give AI the context and goals it needs

AIs tend to give generic answers unless they have context about your work. This section shows you what an AI needs to know to be helpful, and how to make that context persist between sessions. By the end of this section you will have an AI that already knows your research, your methods and your goals, plus five experiments to try with it.

Build good habits for working with AI

How you work with an AI affects the result as much as what you ask for. These habits apply to any task and any AI tool, and they keep you in control of your work and your decisions. By the end of this section you will have seven habits that get you better results from any AI tool, while the thinking and the decisions stay yours.

  • 21

    Find out what you have to disclose

    3 min

    Many journals, funders and institutions now have rules on the use of AI. They cover what you have to disclose, who counts as an author, and whether you may use AI when you review other people’s work. The rules differ from one to the next, and they change.

    In this exercise you will ask Claude for an overview of three journals’ AI policies. Then you will look closely at the policy of a journal you would like to submit to.

    Try it in Claude

    1. Go to your course chat. Ask Claude what journals’ policies say.

    What are three journals in my field that have published AI policies? Link me to their policies, and give me an overview of what the policy is for each.

    1. Pick a journal you would like to submit to. Ask Claude to find its AI policy and answer five questions.

    In the same chat:

    Find the AI policy of [a journal you'd like to submit to] and give me the link. Answer the five questions below from that policy only, not from what you already know.

    1. Do I have to disclose that I used AI, and where does the disclosure go?
    2. Which uses have to be disclosed, and which don't?
    3. Can an AI tool be listed as an author, and who is responsible for the content?
    4. What does it say about figures, images or data made with AI?
    5. May I use AI when I review manuscripts for them?

    For each question, give me a one-sentence answer, the exact quote it rests on, and the heading of the section the quote is in. If the document doesn't answer a question, say so, and tell me which other document might.

    1. Open the policy and find each quote. Claude’s answers tell you where to look. The policy is the source.

    These rules change often. Read the policy again each time you submit.

    Key takeaway

    Before you submit work that AI helped with, read the AI policy of the journal or funder yourself. Disclose what it asks for, in the place it asks for it. You are responsible for the content, however it was made.

    Done

Learn to work agentically

In a chat, you direct every step, so the AI saves you time only while you are there. This section shows you how to hand over a whole workflow, and how to know whether you can trust the result. By the end of this section you will have a tested skill that does part of your work the way you would, and an agent that reports on your field every week.

Find the edge of Claude's evolving capabilities

AI capabilities are advancing rapidly. To be truly AI literate, you'll need to stay adaptive, keep an experimental mindset, and learn to think bigger about what's possible. By the end of this section you will have a first-hand sense of how far AI can go today, and a more ambitious version of one of your own ideas.

Set benchmarks for the progress that matters to you

New models come out often, and their public scores say little about your own work. This section gives you a repeatable way to measure whether AI is getting better at the tasks you care about, and to decide in advance what you will do when it is. By the end of this section you will have your own benchmark, so when a new model comes out you can tell in minutes whether it is better at your work.