Loading

AI Fluency for Scientists (beta)

A structured program that teaches you how to approach your work in an AI-fluent way.

40 lessons3 hrNo completion badge
What you’ll learnBy the end of this course, you’ll be able to
  • Get help analyzing sensitive data without sharing the data
  • Ask for answers you can check, with the code, assumptions and sources shown
  • Hand off a whole workflow, and test whether you can trust the result

Each lesson takes 2 to 7 minutes, and most of them are hands-on exercises in Claude.

What you will build

  • A workspace where Claude already knows your research, so you stop explaining it
  • An agent that finds the new papers in your field and reports to you every week
  • A five-task benchmark that shows whether a new model is better at your work

Who this course is for

Working scientists in the life sciences: bench, computational or clinical. No AI experience needed.

Lay the groundwork

Before you give an AI your work, develop a plan for how you will collaborate with it and what data you feel comfortable sharing with it. By the end of this section you will have an understanding of different approaches for collaborating with AI, and rules for what you want to share.

Give AI the context and goals it needs

AIs tend to give generic answers unless they have context about your work. This section shows you what an AI needs to know to be helpful, and how to make that context persist between sessions. By the end of this section you will have an AI that already knows your research, your methods and your goals, plus five experiments to try with it.

Build good habits for working with AI

How you work with an AI affects the result as much as what you ask for. These habits apply to any task and any AI tool, and they keep you in control of your work and your decisions. By the end of this section you will have seven habits that get you better results from any AI tool, while the thinking and the decisions stay yours.

Learn to work agentically

In a chat, you direct every step, so the AI saves you time only while you are there. This section shows you how to hand over a whole workflow, and how to know whether you can trust the result. By the end of this section you will have a tested skill that does part of your work the way you would, and an agent that reports on your field every week.

Find the edge of Claude's evolving capabilities

AI capabilities are advancing rapidly. To be truly AI literate, you'll need to stay adaptive, keep an experimental mindset, and learn to think bigger about what's possible. By the end of this section you will have a first-hand sense of how far AI can go today, and a more ambitious version of one of your own ideas.

  • 31

    Find the limit: try something you expect to fail

    5 min

    AI can often do a task today that it failed at the last time you tried. This module teaches you to test that for yourself: give the newest model a hard task in one short prompt and see how far it gets.

    First, read how Claude designed a working electronic device. Then ask it to design one for your lab.

    Read, then try it in Claude

    From a short prompt to a working speakerphone

    Anthropic’s science team. Earlier Claude models could not reliably lay out a circuit board. Anthropic tried again with a newer model and a short prompt for a speakerphone. Working in a circuit board company’s design software, Claude drew the circuit, laid out the board, designed the case, and wrote the firmware. Engineers built the prototype, and it worked with no fixes to the circuit. The prototype was not validated or certified.

    Anthropic has a commercial relationship with this company.

    Read the full post

    1. Start a new chat and choose the most capable model in your list. You are looking for the limit of what Claude can do.

    2. Pick a device and send its prompt as it is, without adding detail.

    Pick one

    Sounds when it warms up.

    Design a freezer alarm: a small device that reads a temperature probe in a −80 °C freezer and sounds an alarm if it rises above −70 °C. Give me the circuit diagram, parts list, case, and firmware.

    1. Ask one question from your own experience. You know how a device like this gets used, and what can go wrong. The engineers in the post asked about one device, “Will it work if there is no battery?”

    In the same chat:

    [your question, such as: what happens in a power cut?]
    1. See how far it got. What did Claude finish, and what is missing? Have an engineer check the design before anyone builds it, and don’t rely on it to protect samples or equipment.

    Key takeaway

    What AI can do keeps changing, and it keeps getting better. If it couldn’t do something the last time you tried, try again on the newest model.

    Go deeper

    • Coming soon: Why does the pace of AI feel so fast? Does it feel like the pace of AI is speeding up? Learn why that is, and develop an instinct for how it will progress from here.
    Done

Set benchmarks for the progress that matters to you

New models come out often, and their public scores say little about your own work. This section gives you a repeatable way to measure whether AI is getting better at the tasks you care about, and to decide in advance what you will do when it is. By the end of this section you will have your own benchmark, so when a new model comes out you can tell in minutes whether it is better at your work.