Loading

AI Fluency for Scientists (beta)

A structured program that teaches you how to approach your work in an AI-fluent way.

40 lessons3 hrNo completion badge
What you’ll learnBy the end of this course, you’ll be able to
  • Get help analyzing sensitive data without sharing the data
  • Ask for answers you can check, with the code, assumptions and sources shown
  • Hand off a whole workflow, and test whether you can trust the result

Each lesson takes 2 to 7 minutes, and most of them are hands-on exercises in Claude.

What you will build

  • A workspace where Claude already knows your research, so you stop explaining it
  • An agent that finds the new papers in your field and reports to you every week
  • A five-task benchmark that shows whether a new model is better at your work

Who this course is for

Working scientists in the life sciences: bench, computational or clinical. No AI experience needed.

Lay the groundwork

Before you give an AI your work, develop a plan for how you will collaborate with it and what data you feel comfortable sharing with it. By the end of this section you will have an understanding of different approaches for collaborating with AI, and rules for what you want to share.

Give AI the context and goals it needs

AIs tend to give generic answers unless they have context about your work. This section shows you what an AI needs to know to be helpful, and how to make that context persist between sessions. By the end of this section you will have an AI that already knows your research, your methods and your goals, plus five experiments to try with it.

  • 12

    Give Claude a space to work

    3 min

    You can give Claude standing instructions. Claude already has a set of standing instructions built in, called its system prompt. You can read Claude’s system prompt here. The system prompt is part of Claude’s context, so it is sent along with every message you send.

    There are other ways to give Claude standing instructions that are more flexible than adding global instructions. These include:

    • A folder with files that Claude can reference. It can be a Claude project, a connected third-party cloud drive, or a folder on your computer. Use this approach for context you want Claude to access selectively.
    • A skill. This is a set of standing instructions you can trigger when helpful.
    • Claude’s memory. If it is turned on, Claude takes notes on important things you share and includes those notes in its context.

    What is included in Claude's context window?

    WhatWho writes it, and when Claude reads it
    System promptAnthropic writes it. It is in every chat.
    Global instructionsYou write them. They are in every chat.
    MemoryClaude writes the notes, if memory is turned on. They are in every chat.
    A folder with filesYou and Claude write them. Claude reads a file when the task needs it. In a Claude project, it can read all of them in every chat.
    A skillInstructions for one kind of job. Claude loads them when the skill is triggered.
    Your messageYou write it. It comes after the standing instructions.

    The system prompt, your instructions and memory take up room in every chat. A skill takes up little room until it is used. So do files, unless they are in a Claude project.

    Try it in Claude

    In this exercise you will set up a folder with files where Claude can track important context about your work.

    1. Go to your course chat.

    My goal is to ensure you have the context you need about my work, my goals, my preferences, etc. without me having to tell you every time. I would like to set this up as a folder structure that you have read and write access to. First, give me three different options for where we can create this folder.

    1. Now, have a conversation with Claude. Ask any clarifying questions, and continue until Claude has set up a set of folders for you. If you want it to connect to a third-party cloud provider, ask it for a step-by-step guide on how to do that.

    2. Don’t worry about getting the folder structure exactly right. It’s very easy to change later.

    Key takeaway

    You likely have context that is relevant to some, but not all, of your conversations. Claude can keep this context organized in folders so it can pull it only when relevant.

    Done

Build good habits for working with AI

How you work with an AI affects the result as much as what you ask for. These habits apply to any task and any AI tool, and they keep you in control of your work and your decisions. By the end of this section you will have seven habits that get you better results from any AI tool, while the thinking and the decisions stay yours.

Learn to work agentically

In a chat, you direct every step, so the AI saves you time only while you are there. This section shows you how to hand over a whole workflow, and how to know whether you can trust the result. By the end of this section you will have a tested skill that does part of your work the way you would, and an agent that reports on your field every week.

Find the edge of Claude's evolving capabilities

AI capabilities are advancing rapidly. To be truly AI literate, you'll need to stay adaptive, keep an experimental mindset, and learn to think bigger about what's possible. By the end of this section you will have a first-hand sense of how far AI can go today, and a more ambitious version of one of your own ideas.

Set benchmarks for the progress that matters to you

New models come out often, and their public scores say little about your own work. This section gives you a repeatable way to measure whether AI is getting better at the tasks you care about, and to decide in advance what you will do when it is. By the end of this section you will have your own benchmark, so when a new model comes out you can tell in minutes whether it is better at your work.