Loading

AI Fluency for Scientists (beta)

A structured program that teaches you how to approach your work in an AI-fluent way.

40 lessons3 hrNo completion badge
What you’ll learnBy the end of this course, you’ll be able to
  • Get help analyzing sensitive data without sharing the data
  • Ask for answers you can check, with the code, assumptions and sources shown
  • Hand off a whole workflow, and test whether you can trust the result

Each lesson takes 2 to 7 minutes, and most of them are hands-on exercises in Claude.

What you will build

  • A workspace where Claude already knows your research, so you stop explaining it
  • An agent that finds the new papers in your field and reports to you every week
  • A five-task benchmark that shows whether a new model is better at your work

Who this course is for

Working scientists in the life sciences: bench, computational or clinical. No AI experience needed.

Lay the groundwork

Before you give an AI your work, develop a plan for how you will collaborate with it and what data you feel comfortable sharing with it. By the end of this section you will have an understanding of different approaches for collaborating with AI, and rules for what you want to share.

Give AI the context and goals it needs

AIs tend to give generic answers unless they have context about your work. This section shows you what an AI needs to know to be helpful, and how to make that context persist between sessions. By the end of this section you will have an AI that already knows your research, your methods and your goals, plus five experiments to try with it.

Build good habits for working with AI

How you work with an AI affects the result as much as what you ask for. These habits apply to any task and any AI tool, and they keep you in control of your work and your decisions. By the end of this section you will have seven habits that get you better results from any AI tool, while the thinking and the decisions stay yours.

Learn to work agentically

In a chat, you direct every step, so the AI saves you time only while you are there. This section shows you how to hand over a whole workflow, and how to know whether you can trust the result. By the end of this section you will have a tested skill that does part of your work the way you would, and an agent that reports on your field every week.

  • 28

    Give Claude an outcome, not instructions

    3 min

    When you give Claude steps, it does the job the way you would. When you give it the outcome you want, it can choose a method that you might not have thought of.

    Here is a real case. A university lab had to choose which genes to test in a screen for primary cilia, the antenna-like structures on cells. One focused screen can cost upwards of $20,000, so labs test only a limited list of genes. The usual method is to go through the literature and add candidates to a spreadsheet one at a time. The lab tried giving Claude the target instead, and asking what should be studied.

    In this exercise you will give Claude the same problem both ways and compare the results.

    Try it in Claude

    1. Start a new chat and give Claude the steps. Before you send your first message, turn memory off for this chat only, if it’s on. See how in the Help Center. This is the usual method, written as instructions.

    The steps:

    Search for recent review papers on primary cilia formation in human cells. List the genes they mention. Rank the genes by how many papers mention them. Give me the top 15 in a table, with a one-line reason and a citation for each.

    1. Start a second new chat, so that Claude can’t see the first list. Before you send your first message, turn memory off for this chat only, if it’s on. See how in the Help Center. This time give it the outcome, and say what success looks like.

    The outcome:

    I'm planning a focused genetic screen to learn what controls primary cilia formation in human cells. The screen is expensive, so I can only test 15 genes. It will be a success if the genes turn out to matter and at least some of them are new to the field.

    Choose the 15 genes however you think best. Give me a table with a one-line reason for each, and tell me how you went about it.

    1. Compare the two lists. How many genes are on both? What did Claude consider the second time that the steps left no room for? Which list would you spend $20,000 on?

    Neither way is always better. Give steps when the method matters, such as a protocol that must be the same every time. Give the outcome when you can say what success looks like and you are open to a better method.

    The lab’s own setup went further than a chat: Claude worked from a map of how molecules relate to each other. When Anthropic wrote it up, the lab was still testing whether Claude’s picks beat the spreadsheet. You can read the story. The lab is featured through Anthropic’s AI for Science program, which gives researchers free API credits.

    Key takeaway

    Steps get you your own method, done faster. An outcome, with a clear picture of success, leaves room for a better one.

    Done

Find the edge of Claude's evolving capabilities

AI capabilities are advancing rapidly. To be truly AI literate, you'll need to stay adaptive, keep an experimental mindset, and learn to think bigger about what's possible. By the end of this section you will have a first-hand sense of how far AI can go today, and a more ambitious version of one of your own ideas.

Set benchmarks for the progress that matters to you

New models come out often, and their public scores say little about your own work. This section gives you a repeatable way to measure whether AI is getting better at the tasks you care about, and to decide in advance what you will do when it is. By the end of this section you will have your own benchmark, so when a new model comes out you can tell in minutes whether it is better at your work.