Loading

AI Fluency for Scientists (beta)

A structured program that teaches you how to approach your work in an AI-fluent way.

40 lessons3 hrNo completion badge
What you’ll learnBy the end of this course, you’ll be able to
  • Get help analyzing sensitive data without sharing the data
  • Ask for answers you can check, with the code, assumptions and sources shown
  • Hand off a whole workflow, and test whether you can trust the result

Each lesson takes 2 to 7 minutes, and most of them are hands-on exercises in Claude.

What you will build

  • A workspace where Claude already knows your research, so you stop explaining it
  • An agent that finds the new papers in your field and reports to you every week
  • A five-task benchmark that shows whether a new model is better at your work

Who this course is for

Working scientists in the life sciences: bench, computational or clinical. No AI experience needed.

Lay the groundwork

Before you give an AI your work, develop a plan for how you will collaborate with it and what data you feel comfortable sharing with it. By the end of this section you will have an understanding of different approaches for collaborating with AI, and rules for what you want to share.

Give AI the context and goals it needs

AIs tend to give generic answers unless they have context about your work. This section shows you what an AI needs to know to be helpful, and how to make that context persist between sessions. By the end of this section you will have an AI that already knows your research, your methods and your goals, plus five experiments to try with it.

  • 10

    Give Claude persistent context

    7 min

    In this exercise you will give Claude an instruction, then see whether it carries over to a new chat. You will also practice “feeling around” the edge of Claude’s capabilities: you try something, see where it stops working, and ask Claude why. This is a helpful skill to build, because capabilities change all the time.

    Try it in Claude

    First, on your own

    Suppose you wanted every answer from Claude, in every chat from now on, to come as a table. What steps would you follow to ensure Claude always answers in table form?

    1. Open your course chat.

    Copy and paste this prompt:

    From now on, any answer you give me should be in the form of a table.

    Then ask a question:

    I am experimenting with ways to work in a more AI-fluent way. What makes a good first experiment?

    1. You should get a table.

    Before you go on

    Next, you will start a brand-new chat and ask the same question. Will the answer be a table? Say why.

    1. Now start a new chat. Before you send your first message, turn memory off for this chat only, if it’s on. See how in the Help Center. You should see an empty chat, with none of your earlier messages in it.

    In the new, empty chat, ask the same question:

    I am experimenting with ways to work in a more AI fluent way. What makes a good first experiment?

    1. Claude likely did not answer in the form of a table, so now you need to troubleshoot. When troubleshooting with AI, the best first step is simply to tell it what problem you are having and ask it to help you solve it.

    In the same chat:

    In a different chat, I asked you to answer all my questions in the form of a table, but you did not do that here. What would I have to do for you to answer all my questions as tables in the future? Give me a step-by-step guide.

    1. Claude probably told you to go to Settings and add this as a standing instruction. Follow those steps. If you get confused, ask Claude for help.

    2. Start another new chat. Before you send your first message, turn memory off for this chat only, if it’s on. See how in the Help Center. Again, you should see an empty chat.

    In the new, empty chat, ask the same question again:

    I am experimenting with ways to work in a more AI fluent way. What makes a good first experiment?

    1. This time you should get a table. The table instruction was only an illustration, so go back to Settings and delete the instruction now. If you need help, ask Claude.

    2. Go back to your course chat. It still holds the table instruction you typed there, so undo that too.

    In your course chat:

    You can stop answering in tables now. Answer in whatever form suits the question.

    Key takeaway

    As you work more with AI, you will start to build a system where the AI can access the information it needs to be most helpful to you, so you are not starting from scratch with every conversation. Instructions are one way.

    Done

Build good habits for working with AI

How you work with an AI affects the result as much as what you ask for. These habits apply to any task and any AI tool, and they keep you in control of your work and your decisions. By the end of this section you will have seven habits that get you better results from any AI tool, while the thinking and the decisions stay yours.

Learn to work agentically

In a chat, you direct every step, so the AI saves you time only while you are there. This section shows you how to hand over a whole workflow, and how to know whether you can trust the result. By the end of this section you will have a tested skill that does part of your work the way you would, and an agent that reports on your field every week.

Find the edge of Claude's evolving capabilities

AI capabilities are advancing rapidly. To be truly AI literate, you'll need to stay adaptive, keep an experimental mindset, and learn to think bigger about what's possible. By the end of this section you will have a first-hand sense of how far AI can go today, and a more ambitious version of one of your own ideas.

Set benchmarks for the progress that matters to you

New models come out often, and their public scores say little about your own work. This section gives you a repeatable way to measure whether AI is getting better at the tasks you care about, and to decide in advance what you will do when it is. By the end of this section you will have your own benchmark, so when a new model comes out you can tell in minutes whether it is better at your work.