Loading

AI Fluency for Scientists (beta)

A structured program that teaches you how to approach your work in an AI-fluent way.

40 lessons3 hrNo completion badge
What you’ll learnBy the end of this course, you’ll be able to
  • Get help analyzing sensitive data without sharing the data
  • Ask for answers you can check, with the code, assumptions and sources shown
  • Hand off a whole workflow, and test whether you can trust the result

Each lesson takes 2 to 7 minutes, and most of them are hands-on exercises in Claude.

What you will build

  • A workspace where Claude already knows your research, so you stop explaining it
  • An agent that finds the new papers in your field and reports to you every week
  • A five-task benchmark that shows whether a new model is better at your work

Who this course is for

Working scientists in the life sciences: bench, computational or clinical. No AI experience needed.

Lay the groundwork

Before you give an AI your work, develop a plan for how you will collaborate with it and what data you feel comfortable sharing with it. By the end of this section you will have an understanding of different approaches for collaborating with AI, and rules for what you want to share.

Give AI the context and goals it needs

AIs tend to give generic answers unless they have context about your work. This section shows you what an AI needs to know to be helpful, and how to make that context persist between sessions. By the end of this section you will have an AI that already knows your research, your methods and your goals, plus five experiments to try with it.

  • 7

    Give the AI the right context

    5 min

    Context is everything Claude reads before it replies: your message, the rest of the chat, and any files you attach. Unless memory is on, a new chat starts with nothing from your earlier chats.

    Giving AI the right context is a key AI fluency skill. In this exercise you will ask Claude the same question with different context, to see how that changes the output.

    Try it in Claude

    Let’s start with a literature review, to see how other scientists are using AI. Giving Claude context about your work will allow it to be more helpful.

    1. Open claude.ai in two browser tabs. You’re going to ask the same question in each tab, but in the second one you’ll give more context. Then you’ll compare the two answers.

    In the first tab, paste this prompt and send it:

    Search for credible sources that show how people have used AI to transform how they work.

    Give me a table: what they did, what evidence there is that it worked, and a link.

    In the second tab, fill in the blanks. Read the example below before you send it:

    I'm a [your role] and my work focuses on [your research area]. Search for credible sources that show how people have used AI to transform how they work. I want peer-reviewed studies and reports from serious institutions, not blog posts or marketing.

    Give me a table: what they did, what evidence there is that it worked, and a link.

    How much context is the right amount?

    You might be wondering how much context you need to give the AI. In general, you want to give it the least amount of context it needs to perform the task well. This requires judgment, and you will improve this skill over time.

    Here are three ways a scientist might fill in the blanks above.

    • Not enough: “I'm a biologist and my work focuses on cancer.”

      “Cancer” could mean screening, drug discovery or bench research. Claude can’t tell which, so it may not surface the most helpful information.

    • Just right: “I'm a postdoc in an academic lab and my work focuses on why breast tumors stop responding to hormone therapy, using patient-derived organoids and live imaging.”

      This gives the question, the model system and the method. Claude can judge what is relevant, and it can still find something this person wouldn’t have searched for.

    • Too much: “I'm a third-year postdoc in an academic lab and my work focuses on why ER-positive breast tumors stop responding to tamoxifen, using 12 patient-derived organoid lines imaged every 6 hours on a spinning-disk confocal and segmented in CellProfiler, which is slow, so I think deep-learning segmentation is where AI would help most.”

      More information can bias Claude. It gives weight to every detail you include, so the results can get too narrow.

    1. Send the second prompt. When both tabs have finished, put them side by side to compare the two answers.

    Key takeaway

    Claude reads all the context you provide before it replies. This includes the entire conversation and anything you attach to the chat. Give it enough to judge what is relevant to your work, and not so much that you bias the answer.

    Go deeper

    Done

Build good habits for working with AI

How you work with an AI affects the result as much as what you ask for. These habits apply to any task and any AI tool, and they keep you in control of your work and your decisions. By the end of this section you will have seven habits that get you better results from any AI tool, while the thinking and the decisions stay yours.

Learn to work agentically

In a chat, you direct every step, so the AI saves you time only while you are there. This section shows you how to hand over a whole workflow, and how to know whether you can trust the result. By the end of this section you will have a tested skill that does part of your work the way you would, and an agent that reports on your field every week.

Find the edge of Claude's evolving capabilities

AI capabilities are advancing rapidly. To be truly AI literate, you'll need to stay adaptive, keep an experimental mindset, and learn to think bigger about what's possible. By the end of this section you will have a first-hand sense of how far AI can go today, and a more ambitious version of one of your own ideas.

Set benchmarks for the progress that matters to you

New models come out often, and their public scores say little about your own work. This section gives you a repeatable way to measure whether AI is getting better at the tasks you care about, and to decide in advance what you will do when it is. By the end of this section you will have your own benchmark, so when a new model comes out you can tell in minutes whether it is better at your work.