Loading

AI Fluency for Scientists (beta)

A structured program that teaches you how to approach your work in an AI-fluent way.

40 lessons3 hrNo completion badge
What you’ll learnBy the end of this course, you’ll be able to
  • Get help analyzing sensitive data without sharing the data
  • Ask for answers you can check, with the code, assumptions and sources shown
  • Hand off a whole workflow, and test whether you can trust the result

Each lesson takes 2 to 7 minutes, and most of them are hands-on exercises in Claude.

What you will build

  • A workspace where Claude already knows your research, so you stop explaining it
  • An agent that finds the new papers in your field and reports to you every week
  • A five-task benchmark that shows whether a new model is better at your work

Who this course is for

Working scientists in the life sciences: bench, computational or clinical. No AI experience needed.

Lay the groundwork

Before you give an AI your work, develop a plan for how you will collaborate with it and what data you feel comfortable sharing with it. By the end of this section you will have an understanding of different approaches for collaborating with AI, and rules for what you want to share.

Give AI the context and goals it needs

AIs tend to give generic answers unless they have context about your work. This section shows you what an AI needs to know to be helpful, and how to make that context persist between sessions. By the end of this section you will have an AI that already knows your research, your methods and your goals, plus five experiments to try with it.

  • 11

    Learn how Claude’s memory works

    3 min

    Memory is context that persists from one chat to the next. If memory is turned on, Claude takes notes on what you tell it and brings those notes into later chats. Memory is on by default on personal plans. On paid plans, Claude can also search your past chats.

    What sets memory apart is who decides what to keep. With memory, Claude decides what is worth keeping. The alternative is to manage your context yourself, in a folder of files that Claude can open.

    In this exercise you will find out what Claude remembers about you, read and correct it, and decide how you want to manage your context.

    Try it in Claude

    1. Go to your course chat. Ask Claude what it remembers.

    What do you know about me that I didn't tell you in this conversation? List everything. For each item, tell me where it comes from: your memory, my standing instructions, or somewhere else. If your memory is turned off, tell me that.

    1. Read the memory yourself. Open Settings and find the memory section. You can read and edit what is there. If you can’t find it, ask Claude where it is. If memory is off, or your institution has turned it off, skip to step 3.
    1. Ask Claude to compare the two ways of managing context.

    In the same chat:

    Make me an HTML diagram that compares two ways to keep context from one chat to the next: your memory, and a folder of files that you have access to and can edit for me.

    1. Decide how you want to manage your context. There is no right answer, and you can change your mind later.
    • Memory takes no effort, and it fills in as you work. But Claude chooses what goes in, so you need to read it from time to time.
    • A folder of files holds exactly what you put there, and you can share it or take it to another tool. But you have to keep it up to date.
    • Both also works: memory for how you like to work, and files for the details of each project.

    Key takeaway

    Memory is persistent context, and Claude decides what goes into it. You can manage your context that way, or manage it yourself in files that Claude can open.

    Done

Build good habits for working with AI

How you work with an AI affects the result as much as what you ask for. These habits apply to any task and any AI tool, and they keep you in control of your work and your decisions. By the end of this section you will have seven habits that get you better results from any AI tool, while the thinking and the decisions stay yours.

Learn to work agentically

In a chat, you direct every step, so the AI saves you time only while you are there. This section shows you how to hand over a whole workflow, and how to know whether you can trust the result. By the end of this section you will have a tested skill that does part of your work the way you would, and an agent that reports on your field every week.

Find the edge of Claude's evolving capabilities

AI capabilities are advancing rapidly. To be truly AI literate, you'll need to stay adaptive, keep an experimental mindset, and learn to think bigger about what's possible. By the end of this section you will have a first-hand sense of how far AI can go today, and a more ambitious version of one of your own ideas.

Set benchmarks for the progress that matters to you

New models come out often, and their public scores say little about your own work. This section gives you a repeatable way to measure whether AI is getting better at the tasks you care about, and to decide in advance what you will do when it is. By the end of this section you will have your own benchmark, so when a new model comes out you can tell in minutes whether it is better at your work.