Loading

AI Fluency for Scientists (beta)

A structured program that teaches you how to approach your work in an AI-fluent way.

40 lessons3 hrNo completion badge
What you’ll learnBy the end of this course, you’ll be able to
  • Get help analyzing sensitive data without sharing the data
  • Ask for answers you can check, with the code, assumptions and sources shown
  • Hand off a whole workflow, and test whether you can trust the result

Each lesson takes 2 to 7 minutes, and most of them are hands-on exercises in Claude.

What you will build

  • A workspace where Claude already knows your research, so you stop explaining it
  • An agent that finds the new papers in your field and reports to you every week
  • A five-task benchmark that shows whether a new model is better at your work

Who this course is for

Working scientists in the life sciences: bench, computational or clinical. No AI experience needed.

Lay the groundwork

Before you give an AI your work, develop a plan for how you will collaborate with it and what data you feel comfortable sharing with it. By the end of this section you will have an understanding of different approaches for collaborating with AI, and rules for what you want to share.

Give AI the context and goals it needs

AIs tend to give generic answers unless they have context about your work. This section shows you what an AI needs to know to be helpful, and how to make that context persist between sessions. By the end of this section you will have an AI that already knows your research, your methods and your goals, plus five experiments to try with it.

Build good habits for working with AI

How you work with an AI affects the result as much as what you ask for. These habits apply to any task and any AI tool, and they keep you in control of your work and your decisions. By the end of this section you will have seven habits that get you better results from any AI tool, while the thinking and the decisions stay yours.

Learn to work agentically

In a chat, you direct every step, so the AI saves you time only while you are there. This section shows you how to hand over a whole workflow, and how to know whether you can trust the result. By the end of this section you will have a tested skill that does part of your work the way you would, and an agent that reports on your field every week.

Find the edge of Claude's evolving capabilities

AI capabilities are advancing rapidly. To be truly AI literate, you'll need to stay adaptive, keep an experimental mindset, and learn to think bigger about what's possible. By the end of this section you will have a first-hand sense of how far AI can go today, and a more ambitious version of one of your own ideas.

Set benchmarks for the progress that matters to you

New models come out often, and their public scores say little about your own work. This section gives you a repeatable way to measure whether AI is getting better at the tasks you care about, and to decide in advance what you will do when it is. By the end of this section you will have your own benchmark, so when a new model comes out you can tell in minutes whether it is better at your work.

  • 36

    Learn what a benchmark is

    3 min

    A benchmark is a standard test for AI models. Every model gets the same test, so their scores can be compared. It has three parts:

    • Tasks. A fixed set of questions or problems.
    • Answers. The correct result for each task, decided in advance.
    • A score. The percentage of tasks the model gets right.

    A score only tells you about what the benchmark tests. In this module you will see what four science benchmarks test, then find the one closest to your work.

    Read, then try it in Claude

    Four science benchmarks

    Each one tests something different.

    BenchmarkWhat it testsWhat the model has to do
    GPQAExpert knowledgeAnswer 448 multiple-choice questions in biology, physics and chemistry. PhD-level experts scored 65% in their own field.
    LAB-BenchEveryday biology research tasksAnswer over 2,400 multiple-choice questions that require reading papers and figures, looking things up in databases, and working with DNA and protein sequences.
    SciCodeWriting research codeWrite code to solve 80 research problems from 16 fields. The code is run against tests that scientists wrote.
    BixBenchAnalyzing dataRun over 50 real biology data analyses, and answer nearly 300 questions about the results.
    1. Go to your course chat. Ask Claude which benchmark is closest to your work.

    Which public AI benchmark is closest to my work? Give me the link. Tell me what it tests, describe one task without copying it, and list the parts of my work that it does not test.

    Key takeaway

    A benchmark is a standard test: the same tasks, answers decided in advance, and one score. Before you trust a score, find out what the benchmark tests.

    Done