Loading

AI Fluency for Scientists (beta)

A structured program that teaches you how to approach your work in an AI-fluent way.

40 lessons3 hrNo completion badge
What you’ll learnBy the end of this course, you’ll be able to
  • Get help analyzing sensitive data without sharing the data
  • Ask for answers you can check, with the code, assumptions and sources shown
  • Hand off a whole workflow, and test whether you can trust the result

Each lesson takes 2 to 7 minutes, and most of them are hands-on exercises in Claude.

What you will build

  • A workspace where Claude already knows your research, so you stop explaining it
  • An agent that finds the new papers in your field and reports to you every week
  • A five-task benchmark that shows whether a new model is better at your work

Who this course is for

Working scientists in the life sciences: bench, computational or clinical. No AI experience needed.

Lay the groundwork

Before you give an AI your work, develop a plan for how you will collaborate with it and what data you feel comfortable sharing with it. By the end of this section you will have an understanding of different approaches for collaborating with AI, and rules for what you want to share.

Give AI the context and goals it needs

AIs tend to give generic answers unless they have context about your work. This section shows you what an AI needs to know to be helpful, and how to make that context persist between sessions. By the end of this section you will have an AI that already knows your research, your methods and your goals, plus five experiments to try with it.

Build good habits for working with AI

How you work with an AI affects the result as much as what you ask for. These habits apply to any task and any AI tool, and they keep you in control of your work and your decisions. By the end of this section you will have seven habits that get you better results from any AI tool, while the thinking and the decisions stay yours.

Learn to work agentically

In a chat, you direct every step, so the AI saves you time only while you are there. This section shows you how to hand over a whole workflow, and how to know whether you can trust the result. By the end of this section you will have a tested skill that does part of your work the way you would, and an agent that reports on your field every week.

  • 23

    Learn what a skill is

    5 min

    A skill is a folder that contains a set of written instructions that Claude can follow. Claude reads the full instructions only when a job calls for them. This solves a practical problem. If you reuse a long prompt, such as a funding search, you have to find it and paste it every time. You could add it to your instructions in Settings, but those are added to every chat, whether or not that chat needs them.

    In this exercise you will make a simple skill. To make it easy to test, it has one rule: any time you ask Claude for a description of a dog, every word starts with the letter A. You will read the instructions Claude writes, trim them, look at the parts of the skill, and then test it.

    Try it in Claude

    1. Go to your course chat and ask Claude to make the skill. If Claude saves the skill right away, that is fine. The next steps will change it.

    I want you to make a skill where every time I ask you to describe a dog, you write a description where every word starts with the letter A.

    1. Ask to see the instructions Claude wrote. A skill’s instructions are a plain text file, written in a simple format called markdown.

    In the same chat:

    Show me the markdown instructions you wrote as they would appear if I opened the file. My goal is to understand the anatomy of a skill.

    1. Give Claude feedback about how to improve the skill.

    In the same chat:

    Is all of this really necessary? What if we only kept the first rule and nothing else?

    1. Ask for a diagram of the skill’s parts.

    In the same chat:

    Now create a diagram to show me all the components of this skill: what each component is and does, and what it actually looks like.

    1. Ask Claude to create the skill. If it already saved one in step 1, it should replace it with the shorter version. If Claude can’t save skills for you, ask it for a step-by-step guide.

    In the same chat:

    Great, create the skill.

    1. Start a new chat, so that Claude can’t see this conversation and only the skill carries over. Before you send your first message, turn memory off for this chat only, if it’s on. See how in the Help Center. You should see an empty chat.

    In the new chat:

    Describe a dog.

    The figure below shows a whole skill, taken apart: a folder with a name, and inside it a file of written instructions. Its three example skills are everyday ones, made up to show the idea.

    What is inside a skill?

    A skill is an ordinary folder with a text file of instructions inside. The file tells the AI how you want the job done, in plain English. It is written in Markdown, which is ordinary text with a few symbols: # for a heading, - for a list item. The lines at the top say what the skill is called and when to use it.

    Look inside three skills

    You type “Plan my day.” The AI opens day-planner/SKILL.md and follows it.

    markdown
    ---
    name: day-planner
    description: Use this when I ask you to plan my day.
    ---
    
    # Day planner
    
    ## Steps
    
    - Check my email for anything I need to do.
    - Check my calendar for anything I need to do.
    - Make one plan for the day, with a time for each thing.
    
    ## Keep in mind
    
    - Put anything due today first.
    - Say where each thing came from: email or calendar.
    - Keep noon to 1:00 free for lunch.
    - Don't reply to any email or change my calendar. Only make the plan.

    These three skills are made up to show the idea.

    Read the files: every line is something you could have typed yourself.

    Key takeaway

    A skill is a set of written instructions that Claude opens when a job calls for it. You can read it, question it and trim it. Keep only what a colleague would need to do the job.

    Done

Find the edge of Claude's evolving capabilities

AI capabilities are advancing rapidly. To be truly AI literate, you'll need to stay adaptive, keep an experimental mindset, and learn to think bigger about what's possible. By the end of this section you will have a first-hand sense of how far AI can go today, and a more ambitious version of one of your own ideas.

Set benchmarks for the progress that matters to you

New models come out often, and their public scores say little about your own work. This section gives you a repeatable way to measure whether AI is getting better at the tasks you care about, and to decide in advance what you will do when it is. By the end of this section you will have your own benchmark, so when a new model comes out you can tell in minutes whether it is better at your work.