Loading

AI Fluency for Scientists (beta)

A structured program that teaches you how to approach your work in an AI-fluent way.

40 lessons3 hrNo completion badge
What you’ll learnBy the end of this course, you’ll be able to
  • Get help analyzing sensitive data without sharing the data
  • Ask for answers you can check, with the code, assumptions and sources shown
  • Hand off a whole workflow, and test whether you can trust the result

Each lesson takes 2 to 7 minutes, and most of them are hands-on exercises in Claude.

What you will build

  • A workspace where Claude already knows your research, so you stop explaining it
  • An agent that finds the new papers in your field and reports to you every week
  • A five-task benchmark that shows whether a new model is better at your work

Who this course is for

Working scientists in the life sciences: bench, computational or clinical. No AI experience needed.

Lay the groundwork

Before you give an AI your work, develop a plan for how you will collaborate with it and what data you feel comfortable sharing with it. By the end of this section you will have an understanding of different approaches for collaborating with AI, and rules for what you want to share.

Give AI the context and goals it needs

AIs tend to give generic answers unless they have context about your work. This section shows you what an AI needs to know to be helpful, and how to make that context persist between sessions. By the end of this section you will have an AI that already knows your research, your methods and your goals, plus five experiments to try with it.

Build good habits for working with AI

How you work with an AI affects the result as much as what you ask for. These habits apply to any task and any AI tool, and they keep you in control of your work and your decisions. By the end of this section you will have seven habits that get you better results from any AI tool, while the thinking and the decisions stay yours.

Learn to work agentically

In a chat, you direct every step, so the AI saves you time only while you are there. This section shows you how to hand over a whole workflow, and how to know whether you can trust the result. By the end of this section you will have a tested skill that does part of your work the way you would, and an agent that reports on your field every week.

  • 29

    Learn what an agent is

    7 min

    An agent is an AI that works toward a goal on its own. It takes a step, checks what came back, decides what to do next, and repeats until the job is done.

    In this exercise you will build an agent that sends you a weekly report on what is new in your field. You will do the work with Claude once, turn it into a skill, and then make it run on its own every Monday.

    Try it in Claude

    1. Go to your course chat.

    What are the most interesting things that have come out in the past week related to my line of work? Include news, new papers and preprints. Give me a link and a date for each one.

    1. Give Claude feedback on what it found. For example, “I already knew about these,” or “this one is outside my area.” Then ask what you are missing.

    In the same chat:

    What else might I not think to look up, but would be helpful for me to keep tabs on? Pull those in too.

    1. Ask for one idea. When you get it, tell Claude what would make it even more helpful.

    In the same chat:

    Based on all of this, give me one idea for something I might do differently in my work.

    1. Turn the work you just did into a skill. You can then trigger the report at any time. If Claude can’t save skills for you, ask it for a step-by-step guide.

    In the same chat:

    I would love to get a report like this every week. Set up a skill so that when I say “give me my weekly news report,” you do all of this again, with my feedback built in.

    1. Ask Claude to compare a skill with an agent. Notice which pieces the agent has that your skill does not.

    In the same chat:

    I want to turn this skill into an agent. First I want to understand the difference. Make me a visualization that compares the anatomy of this skill with the anatomy of an agent that has the same objective, so I can see what additional pieces would turn this into an agent.

    1. Make it run on its own. Talk it through with Claude until everything is set up. If your plan can’t schedule work, trigger the skill yourself each Monday.

    In the same chat:

    I want this to run every Monday at 9 a.m. We will need to figure out the best way for me to receive these news briefings. Give me your top three recommendations and what, if true, would make each recommendation the best one. Then go ahead and build the agent.

    1. Ask for a diagram of the workflow.

    In the same chat:

    Now make a diagram to help me understand the workflow that the agent will follow, broken down into granular steps, with an input and an output at every step.

    Key takeaway

    An agent is an AI that works toward a goal on its own. One way to build one is to do the work with Claude once, save it as a skill, and then give the skill a schedule.

    Done

Find the edge of Claude's evolving capabilities

AI capabilities are advancing rapidly. To be truly AI literate, you'll need to stay adaptive, keep an experimental mindset, and learn to think bigger about what's possible. By the end of this section you will have a first-hand sense of how far AI can go today, and a more ambitious version of one of your own ideas.

Set benchmarks for the progress that matters to you

New models come out often, and their public scores say little about your own work. This section gives you a repeatable way to measure whether AI is getting better at the tasks you care about, and to decide in advance what you will do when it is. By the end of this section you will have your own benchmark, so when a new model comes out you can tell in minutes whether it is better at your work.