Loading

AI Fluency for Scientists (beta)

A structured program that teaches you how to approach your work in an AI-fluent way.

40 lessons3 hrNo completion badge
What you’ll learnBy the end of this course, you’ll be able to
  • Get help analyzing sensitive data without sharing the data
  • Ask for answers you can check, with the code, assumptions and sources shown
  • Hand off a whole workflow, and test whether you can trust the result

Each lesson takes 2 to 7 minutes, and most of them are hands-on exercises in Claude.

What you will build

  • A workspace where Claude already knows your research, so you stop explaining it
  • An agent that finds the new papers in your field and reports to you every week
  • A five-task benchmark that shows whether a new model is better at your work

Who this course is for

Working scientists in the life sciences: bench, computational or clinical. No AI experience needed.

Lay the groundwork

Before you give an AI your work, develop a plan for how you will collaborate with it and what data you feel comfortable sharing with it. By the end of this section you will have an understanding of different approaches for collaborating with AI, and rules for what you want to share.

Give AI the context and goals it needs

AIs tend to give generic answers unless they have context about your work. This section shows you what an AI needs to know to be helpful, and how to make that context persist between sessions. By the end of this section you will have an AI that already knows your research, your methods and your goals, plus five experiments to try with it.

  • 13

    Let Claude interview you

    7 min

    You do not have to guess what context Claude needs. You can ask Claude to interview you, so that it draws out what it needs to know about your work.

    In this exercise Claude will interview you and use your answers to fill in the files you set up. Then you will give your five experiments a file of their own.

    Try it in Claude

    1. Go to your course chat, where Claude set up your folder and files. Attach the “sharing rules” file from lesson 5. If you can't find the file, ask Claude for help.

    In your course chat:

    Add the attached “sharing rules” file to my folder.

    Then interview me so you can fill in the files you set up for me. Ask one question at a time, ten at most.

    Then fill in the files and keep me updated on what you are doing.

    1. Answer Claude’s questions one at a time. Type or speak, and keep it quick. Rough answers are fine. Stay within your sharing rules.

    2. Open the files yourself and read them. Don’t rely on the summary Claude shows you in the chat. Leave the chat and go to the folder Claude set up for you:

      On your computer: open Finder (Mac) or File Explorer (Windows), go to the folder, and double-click each file.

      In a cloud drive, such as Google Drive: open the drive in your browser, go to the folder, and click each file.

      Can’t find the folder? Ask Claude: “Where exactly did you save my files? Give me the full location.”

    1. Give your five experiments a file of their own. You will use it to track what happens when you try them.

    In the same chat:

    Add a file called “experiments” to my folder, as a table with three columns: Experiment, Hypothesis and Results. Fill in the first two columns with the five experiments you gave me earlier in this conversation and the hypothesis for each, one experiment per row. Leave the Results column empty.

    Tell me if any experiment needs material that my sharing rules say not to share, and suggest an openly available substitute.

    1. Open the experiments file. You should see five rows, with the Results column empty. Fill in a result each time you try an experiment.

    What the file might look like

    This file belongs to a postdoc who studies why some breast tumors stop responding to hormone therapy. The Results column is empty, because they haven’t tried any of the experiments yet.

    ExperimentHypothesisResults
    Have Claude draft the weekly imaging plan from the protocol and the microscope bookings.Claude can save me an hour of planning each week.
    Ask Claude to flag outliers in my organoid size measurements before I analyze them.Claude can make my analysis more reliable by catching bad wells that I miss by eye.
    Have Claude list new papers on endocrine resistance every Monday.Claude can keep me up to date by scanning journals I wouldn’t otherwise look at.
    Ask Claude to critique my figure drafts as a skeptical reviewer would.Claude can make my figures clearer by raising objections before my PI sees them.
    Have Claude write a script that matches image files to plate maps.Claude can save me two hours of matching by hand in every experiment.

    The example is made up to show the idea.

    Key takeaway

    You don’t have to guess what context Claude needs. When a task depends on knowledge that is in your head, ask Claude to interview you and to write down the answers.

    Done

Build good habits for working with AI

How you work with an AI affects the result as much as what you ask for. These habits apply to any task and any AI tool, and they keep you in control of your work and your decisions. By the end of this section you will have seven habits that get you better results from any AI tool, while the thinking and the decisions stay yours.

Learn to work agentically

In a chat, you direct every step, so the AI saves you time only while you are there. This section shows you how to hand over a whole workflow, and how to know whether you can trust the result. By the end of this section you will have a tested skill that does part of your work the way you would, and an agent that reports on your field every week.

Find the edge of Claude's evolving capabilities

AI capabilities are advancing rapidly. To be truly AI literate, you'll need to stay adaptive, keep an experimental mindset, and learn to think bigger about what's possible. By the end of this section you will have a first-hand sense of how far AI can go today, and a more ambitious version of one of your own ideas.

Set benchmarks for the progress that matters to you

New models come out often, and their public scores say little about your own work. This section gives you a repeatable way to measure whether AI is getting better at the tasks you care about, and to decide in advance what you will do when it is. By the end of this section you will have your own benchmark, so when a new model comes out you can tell in minutes whether it is better at your work.