Loading

AI Fluency for Scientists (beta)

A structured program that teaches you how to approach your work in an AI-fluent way.

40 lessons3 hrNo completion badge
What you’ll learnBy the end of this course, you’ll be able to
  • Get help analyzing sensitive data without sharing the data
  • Ask for answers you can check, with the code, assumptions and sources shown
  • Hand off a whole workflow, and test whether you can trust the result

Each lesson takes 2 to 7 minutes, and most of them are hands-on exercises in Claude.

What you will build

  • A workspace where Claude already knows your research, so you stop explaining it
  • An agent that finds the new papers in your field and reports to you every week
  • A five-task benchmark that shows whether a new model is better at your work

Who this course is for

Working scientists in the life sciences: bench, computational or clinical. No AI experience needed.

Lay the groundwork

Before you give an AI your work, develop a plan for how you will collaborate with it and what data you feel comfortable sharing with it. By the end of this section you will have an understanding of different approaches for collaborating with AI, and rules for what you want to share.

Give AI the context and goals it needs

AIs tend to give generic answers unless they have context about your work. This section shows you what an AI needs to know to be helpful, and how to make that context persist between sessions. By the end of this section you will have an AI that already knows your research, your methods and your goals, plus five experiments to try with it.

Build good habits for working with AI

How you work with an AI affects the result as much as what you ask for. These habits apply to any task and any AI tool, and they keep you in control of your work and your decisions. By the end of this section you will have seven habits that get you better results from any AI tool, while the thinking and the decisions stay yours.

Learn to work agentically

In a chat, you direct every step, so the AI saves you time only while you are there. This section shows you how to hand over a whole workflow, and how to know whether you can trust the result. By the end of this section you will have a tested skill that does part of your work the way you would, and an agent that reports on your field every week.

Find the edge of Claude's evolving capabilities

AI capabilities are advancing rapidly. To be truly AI literate, you'll need to stay adaptive, keep an experimental mindset, and learn to think bigger about what's possible. By the end of this section you will have a first-hand sense of how far AI can go today, and a more ambitious version of one of your own ideas.

  • 34

    Push the data capabilities: bring your data together

    3 min

    One way AI can transform your work is with data. It can reconcile different kinds of data, handle huge amounts of it, and work with data that is unorganized, unclean or qualitative.

    Many research questions span data that is kept in separate places. Joining it by hand is possible but slow, so those questions often go unanswered.

    In this exercise you will give Claude two very different open datasets and ask it to bring them together. Then you will ask what data you should collect next.

    Try it in Claude

    The two datasets describe the same protein and have little else in common:

    • A 3D structure. The positions of the atoms in human hemoglobin, measured by X-ray crystallography. It is mostly coordinates.
    • Written notes on genetic variants. A curated record of the variants found in one of hemoglobin’s two kinds of chain, summarized from published papers. It is mostly text.
    1. Download both files: the 3D structure from the Protein Data Bank and the notes on variants from UniProt. If one opens as text in your browser, save the page as a file.
    1. Go to your course chat and attach both files. Ask Claude to bring them together.

    Send with the two files:

    Here are two very different datasets about human hemoglobin: its 3D structure, and notes on the known variants of its beta chain.

    Bring them together. Read the note on each variant, group the variants by the effect it describes, and show them on a 3D structure that I can rotate and click. Then tell me what pattern appears that I couldn't see in either dataset alone.

    1. Explore what Claude made. Then check one variant: find the sickle cell variant and click it. The two datasets number their positions differently, so it is position 7 in the notes and position 6 in the structure. See whether Claude noticed.

    2. Ask what to collect next. A new view of existing data is most useful when it points to the next piece of research.

    In the same chat:

    What data should I go and collect that would build on what this analysis suggests? Give me three options. For each one, say what question it would answer and what result would surprise you.

    Key takeaway

    Bringing very different kinds of data together used to be too slow to attempt. Now you can ask for it, look for the pattern that neither dataset shows alone, and use it to decide what to collect next.

    Done

Set benchmarks for the progress that matters to you

New models come out often, and their public scores say little about your own work. This section gives you a repeatable way to measure whether AI is getting better at the tasks you care about, and to decide in advance what you will do when it is. By the end of this section you will have your own benchmark, so when a new model comes out you can tell in minutes whether it is better at your work.