Loading

AI Fluency for Scientists (beta)

A structured program that teaches you how to approach your work in an AI-fluent way.

40 lessons3 hrNo completion badge
What you’ll learnBy the end of this course, you’ll be able to
  • Get help analyzing sensitive data without sharing the data
  • Ask for answers you can check, with the code, assumptions and sources shown
  • Hand off a whole workflow, and test whether you can trust the result

Each lesson takes 2 to 7 minutes, and most of them are hands-on exercises in Claude.

What you will build

  • A workspace where Claude already knows your research, so you stop explaining it
  • An agent that finds the new papers in your field and reports to you every week
  • A five-task benchmark that shows whether a new model is better at your work

Who this course is for

Working scientists in the life sciences: bench, computational or clinical. No AI experience needed.

Lay the groundwork

Before you give an AI your work, develop a plan for how you will collaborate with it and what data you feel comfortable sharing with it. By the end of this section you will have an understanding of different approaches for collaborating with AI, and rules for what you want to share.

Give AI the context and goals it needs

AIs tend to give generic answers unless they have context about your work. This section shows you what an AI needs to know to be helpful, and how to make that context persist between sessions. By the end of this section you will have an AI that already knows your research, your methods and your goals, plus five experiments to try with it.

Build good habits for working with AI

How you work with an AI affects the result as much as what you ask for. These habits apply to any task and any AI tool, and they keep you in control of your work and your decisions. By the end of this section you will have seven habits that get you better results from any AI tool, while the thinking and the decisions stay yours.

Learn to work agentically

In a chat, you direct every step, so the AI saves you time only while you are there. This section shows you how to hand over a whole workflow, and how to know whether you can trust the result. By the end of this section you will have a tested skill that does part of your work the way you would, and an agent that reports on your field every week.

Find the edge of Claude's evolving capabilities

AI capabilities are advancing rapidly. To be truly AI literate, you'll need to stay adaptive, keep an experimental mindset, and learn to think bigger about what's possible. By the end of this section you will have a first-hand sense of how far AI can go today, and a more ambitious version of one of your own ideas.

  • 33

    Push the visualization capabilities: ask what it can show you

    5 min

    One way AI can transform your work is visually. It can make things you would not have the time or the skills to make yourself, such as detailed 3D renderings, animations and interactive figures.

    In this exercise you will pick an open dataset, ask Claude what it could show you that you might not know it can make, and have it build one of its ideas. Then you will ask it to make the figure more interactive.

    Try it in Claude

    1. Pick one of these three open datasets and download it. If it opens as text in your browser, save the page as a file.

    Pick one

    Size, mass, orbit and distance.

    Every confirmed planet outside our solar system, a spreadsheet file.

    Download from NASA Exoplanet Archive

    Source: NASA Exoplanet Archive, operated by Caltech. Credit it if you publish from this data.

    1. Go to your course chat and attach the file.

    Send with the file:

    Tell me in two lines what is in this file.

    1. Ask what Claude could show you.

    In the same chat:

    What could you show me from this data that I might not know you can make? Give me three ideas, including 3D, animated or interactive figures. For each one, say what I would see that I can't see now.

    1. Pick the idea that interests you most, and ask Claude to build it.

    In the same chat:

    Build idea number [the number of the idea you picked].

    1. Check three values in the figure against the data they came from. Open the file to see that data. A first version may have faults, such as a wrong label, missing points or a control that does nothing. Tell Claude what you see and ask it to fix it.

    2. Now make the figure more interactive.

    In the same chat:

    Now make this figure more interactive, so that I can explore the data and not only look at it. Let me choose what is shown and what is compared, step or play through it, and click any point to see the values behind it.

    Then give me one question about this data that I could only answer by playing with the figure.

    Key takeaway

    You can’t ask for what you don’t know is possible. Before you tell an AI what to make, ask what it could make.

    Done

Set benchmarks for the progress that matters to you

New models come out often, and their public scores say little about your own work. This section gives you a repeatable way to measure whether AI is getting better at the tasks you care about, and to decide in advance what you will do when it is. By the end of this section you will have your own benchmark, so when a new model comes out you can tell in minutes whether it is better at your work.