Loading

AI Fluency for Scientists (beta)

A structured program that teaches you how to approach your work in an AI-fluent way.

40 lessons3 hrNo completion badge
What you’ll learnBy the end of this course, you’ll be able to
  • Get help analyzing sensitive data without sharing the data
  • Ask for answers you can check, with the code, assumptions and sources shown
  • Hand off a whole workflow, and test whether you can trust the result

Each lesson takes 2 to 7 minutes, and most of them are hands-on exercises in Claude.

What you will build

  • A workspace where Claude already knows your research, so you stop explaining it
  • An agent that finds the new papers in your field and reports to you every week
  • A five-task benchmark that shows whether a new model is better at your work

Who this course is for

Working scientists in the life sciences: bench, computational or clinical. No AI experience needed.

Lay the groundwork

Before you give an AI your work, develop a plan for how you will collaborate with it and what data you feel comfortable sharing with it. By the end of this section you will have an understanding of different approaches for collaborating with AI, and rules for what you want to share.

  • 4

    Read your AI tool’s privacy policy

    3 min

    When you share your work with an AI tool, you should know how it is stored and used.

    In this exercise you will ask Claude questions about its privacy policy, and then check the answers yourself.

    Try it in Claude

    1. Open claude.ai and start a new chat. The prompt links to Claude’s privacy policy. (Team and Enterprise plans are covered by Anthropic’s Commercial Terms and Data Processing Addendum, or by your institution’s own agreement, so ask your administrator which applies, and give Claude that document instead.) If Claude can’t open the link, turn on web search or attach the document.

    Read this privacy policy: https://www.anthropic.com/legal/privacy

    Answer the questions below from this document only.
    1. How is my data used, and stored?
    2. Is my data used to train models, and what choices do I have?

    For each question, give me a short answer, and cite the specific language from the privacy policy.

    1. Find each quote in the policy and read the whole section around it. Claude will cite its sources and tell you where to look. This allows you to validate its answers.

    2. Ask Claude for a diagram of where your material goes.

    In the same chat:

    Make me a diagram of what happens to something I upload, according to this document.

    1. If you'd like to change any settings based on Claude's answers, go ahead and follow its instructions to do so.

    A privacy policy tells you what the provider does with your material. Keep in mind that your institution, your funders and your data agreements decide what you can share, and their rules may be stricter.

    Key takeaway

    Read the privacy policy of any AI tool you plan to share data with. An AI can help you answer questions about a document, and you can validate the answers yourself. Policies change, so read it again from time to time.

    Done

Give AI the context and goals it needs

AIs tend to give generic answers unless they have context about your work. This section shows you what an AI needs to know to be helpful, and how to make that context persist between sessions. By the end of this section you will have an AI that already knows your research, your methods and your goals, plus five experiments to try with it.

Build good habits for working with AI

How you work with an AI affects the result as much as what you ask for. These habits apply to any task and any AI tool, and they keep you in control of your work and your decisions. By the end of this section you will have seven habits that get you better results from any AI tool, while the thinking and the decisions stay yours.

Learn to work agentically

In a chat, you direct every step, so the AI saves you time only while you are there. This section shows you how to hand over a whole workflow, and how to know whether you can trust the result. By the end of this section you will have a tested skill that does part of your work the way you would, and an agent that reports on your field every week.

Find the edge of Claude's evolving capabilities

AI capabilities are advancing rapidly. To be truly AI literate, you'll need to stay adaptive, keep an experimental mindset, and learn to think bigger about what's possible. By the end of this section you will have a first-hand sense of how far AI can go today, and a more ambitious version of one of your own ideas.

Set benchmarks for the progress that matters to you

New models come out often, and their public scores say little about your own work. This section gives you a repeatable way to measure whether AI is getting better at the tasks you care about, and to decide in advance what you will do when it is. By the end of this section you will have your own benchmark, so when a new model comes out you can tell in minutes whether it is better at your work.