Loading

AI Fluency for Scientists (beta)

A structured program that teaches you how to approach your work in an AI-fluent way.

40 lessons3 hrNo completion badge
What you’ll learnBy the end of this course, you’ll be able to
  • Get help analyzing sensitive data without sharing the data
  • Ask for answers you can check, with the code, assumptions and sources shown
  • Hand off a whole workflow, and test whether you can trust the result

Each lesson takes 2 to 7 minutes, and most of them are hands-on exercises in Claude.

What you will build

  • A workspace where Claude already knows your research, so you stop explaining it
  • An agent that finds the new papers in your field and reports to you every week
  • A five-task benchmark that shows whether a new model is better at your work

Who this course is for

Working scientists in the life sciences: bench, computational or clinical. No AI experience needed.

Lay the groundwork

Before you give an AI your work, develop a plan for how you will collaborate with it and what data you feel comfortable sharing with it. By the end of this section you will have an understanding of different approaches for collaborating with AI, and rules for what you want to share.

Give AI the context and goals it needs

AIs tend to give generic answers unless they have context about your work. This section shows you what an AI needs to know to be helpful, and how to make that context persist between sessions. By the end of this section you will have an AI that already knows your research, your methods and your goals, plus five experiments to try with it.

Build good habits for working with AI

How you work with an AI affects the result as much as what you ask for. These habits apply to any task and any AI tool, and they keep you in control of your work and your decisions. By the end of this section you will have seven habits that get you better results from any AI tool, while the thinking and the decisions stay yours.

Learn to work agentically

In a chat, you direct every step, so the AI saves you time only while you are there. This section shows you how to hand over a whole workflow, and how to know whether you can trust the result. By the end of this section you will have a tested skill that does part of your work the way you would, and an agent that reports on your field every week.

Find the edge of Claude's evolving capabilities

AI capabilities are advancing rapidly. To be truly AI literate, you'll need to stay adaptive, keep an experimental mindset, and learn to think bigger about what's possible. By the end of this section you will have a first-hand sense of how far AI can go today, and a more ambitious version of one of your own ideas.

Set benchmarks for the progress that matters to you

New models come out often, and their public scores say little about your own work. This section gives you a repeatable way to measure whether AI is getting better at the tasks you care about, and to decide in advance what you will do when it is. By the end of this section you will have your own benchmark, so when a new model comes out you can tell in minutes whether it is better at your work.

  • 38

    Run it twice

    3 min

    Claude doesn’t give exactly the same answer twice, so one run of a benchmark is like a single measurement. You need a replicate.

    In this exercise you will run your benchmark twice and see how much the result varies when nothing has changed.

    Try it in Claude

    1. Start a new chat, so that nothing you said earlier affects the result. Before you send your first message, turn memory off for this chat only, if it’s on. See how in the Help Center. Run your benchmark. You should get a table of five items, each marked pass or fail, with no questions first.

    Run my benchmark.

    1. Start a second new chat, so that Claude can’t reread its first answers. Before you send your first message, turn memory off for this chat only, if it’s on. See how in the Help Center. Send the same prompt.

    2. Compare the two tables. Nothing changed between the runs, so any item that changed is noise. Keep both tables. They are your baseline for the next time a new model comes out.

    Key takeaway

    Before you believe a change in any AI result, run the same test twice. A gain that is no bigger than the difference between those two runs is not a gain.

    Done