Loading

AI Fluency for Scientists (beta)

A structured program that teaches you how to approach your work in an AI-fluent way.

40 lessons3 hrNo completion badge
What you’ll learnBy the end of this course, you’ll be able to
  • Get help analyzing sensitive data without sharing the data
  • Ask for answers you can check, with the code, assumptions and sources shown
  • Hand off a whole workflow, and test whether you can trust the result

Each lesson takes 2 to 7 minutes, and most of them are hands-on exercises in Claude.

What you will build

  • A workspace where Claude already knows your research, so you stop explaining it
  • An agent that finds the new papers in your field and reports to you every week
  • A five-task benchmark that shows whether a new model is better at your work

Who this course is for

Working scientists in the life sciences: bench, computational or clinical. No AI experience needed.

Lay the groundwork

Before you give an AI your work, develop a plan for how you will collaborate with it and what data you feel comfortable sharing with it. By the end of this section you will have an understanding of different approaches for collaborating with AI, and rules for what you want to share.

Give AI the context and goals it needs

AIs tend to give generic answers unless they have context about your work. This section shows you what an AI needs to know to be helpful, and how to make that context persist between sessions. By the end of this section you will have an AI that already knows your research, your methods and your goals, plus five experiments to try with it.

Build good habits for working with AI

How you work with an AI affects the result as much as what you ask for. These habits apply to any task and any AI tool, and they keep you in control of your work and your decisions. By the end of this section you will have seven habits that get you better results from any AI tool, while the thinking and the decisions stay yours.

Learn to work agentically

In a chat, you direct every step, so the AI saves you time only while you are there. This section shows you how to hand over a whole workflow, and how to know whether you can trust the result. By the end of this section you will have a tested skill that does part of your work the way you would, and an agent that reports on your field every week.

  • 25

    Scope a skill for your own work

    5 min

    Scoping a skill is a bit of an art. A skill is a set of written instructions that Claude opens when a job matches it. A well-scoped skill is three things:

    • Useful. It does something you need, and need often.
    • A good use of what AI can do. It plays to the AI’s strengths, such as reading, sorting, reshaping and drafting.
    • Verifiable. You can check whether the result is right.

    In this exercise you will scope a skill for your own work, ask Claude to write it, and trim its instructions.

    Try it in Claude

    Examples of well-scoped skills

    A skill can cover one step, or several steps that belong together.

    The skillWhy it is well scoped
    Run clean-up. Turn this plate-reader export into a table with the columns well, sample, replicate and value. Flag any replicate that differs from the others by more than 20%, and add one summary row per sample. Change no values, and list any rows you couldn’t place.You need it after every run. Reshaping and flagging is slow for you and quick for an AI. You can spot-check the values against the export.
    Bench sheet. From this protocol and my number of samples, give the volume of each reagent with 10% extra, and show the arithmetic.You need it before every experiment. An AI can read a protocol and scale it. The arithmetic is shown, so you can check each line.
    Reviewer comments. Split this decision letter into a table with one comment per row, word for word, numbered R1.1, R1.2 and so on. Group the comments that ask for the same thing, and mark each one as new analysis, a text change or a rebuttal. Leave an empty column for my response.Every revision starts this way. An AI is good at sorting long text. The comments are word for word, so you can check them against the letter.
    Methods paragraph. Turn these bench notes into the methods paragraph for this one assay. Use only what is written, and list what is missing.You write one for every assay. An AI drafts well from notes. It uses only what is written, so you can check it against your notes.
    Action list. From these meeting notes, list each action, its owner and its due date. Write “unassigned” rather than guess.You need it after every meeting. An AI is good at pulling items out of messy notes. You were in the room, so you can tell what is missing.
    1. Now think about your own work. What is a skill you might try? If you need ideas, think of the jobs you repeat most often, or look at your “workflow steps” file.

    Describe what you want

    A sentence or two is enough.

    There are two ways to make a skill. You can tell Claude what you want upfront, or you can do the work first and then ask Claude to turn what you did into a skill. For now, ask Claude upfront.

    1. Go to your course chat and ask Claude to help you scope it. Claude’s answer is advice, and you know your work better than it does. Push back where you disagree.

    I want to make a skill. Here is what I want it to do: [the skill you want]

    Help me scope it, so that it is useful, a good use of what you can do, and verifiable. Don't make the skill yet.

    1. Ask Claude to write the skill, then read the instructions. Get rid of anything confusing or unnecessary. Then tell Claude to save the skill, and give it a name you will remember. If Claude can’t save skills for you, ask it for a step-by-step guide.

    In the same chat:

    Now write the skill. Show me the markdown instructions before you save it.

    1. Give your skill a trigger. This is optional. A trigger is a slash command or a short phrase that runs the skill whenever you want it.

    In the same chat:

    Give this skill a short trigger, such as a slash command or a phrase, so that I can run it whenever I want. Tell me exactly what to type.

    Key takeaway

    Scoping a skill is a bit of an art. Aim for a skill that is useful, a good use of what AI can do, and verifiable. Then read its instructions, and cut anything confusing or unnecessary.

    Done

Find the edge of Claude's evolving capabilities

AI capabilities are advancing rapidly. To be truly AI literate, you'll need to stay adaptive, keep an experimental mindset, and learn to think bigger about what's possible. By the end of this section you will have a first-hand sense of how far AI can go today, and a more ambitious version of one of your own ideas.

Set benchmarks for the progress that matters to you

New models come out often, and their public scores say little about your own work. This section gives you a repeatable way to measure whether AI is getting better at the tasks you care about, and to decide in advance what you will do when it is. By the end of this section you will have your own benchmark, so when a new model comes out you can tell in minutes whether it is better at your work.