Loading

AI Fluency for Scientists (beta)

A structured program that teaches you how to approach your work in an AI-fluent way.

40 lessons3 hrNo completion badge
What you’ll learnBy the end of this course, you’ll be able to
  • Get help analyzing sensitive data without sharing the data
  • Ask for answers you can check, with the code, assumptions and sources shown
  • Hand off a whole workflow, and test whether you can trust the result

Each lesson takes 2 to 7 minutes, and most of them are hands-on exercises in Claude.

What you will build

  • A workspace where Claude already knows your research, so you stop explaining it
  • An agent that finds the new papers in your field and reports to you every week
  • A five-task benchmark that shows whether a new model is better at your work

Who this course is for

Working scientists in the life sciences: bench, computational or clinical. No AI experience needed.

Lay the groundwork

Before you give an AI your work, develop a plan for how you will collaborate with it and what data you feel comfortable sharing with it. By the end of this section you will have an understanding of different approaches for collaborating with AI, and rules for what you want to share.

  • 2

    See how scientists are using AI

    3 min

    The ways scientists use AI cluster around a few kinds of work. In Anthropic’s report on how researchers use Claude, four of them make up about 80% of research sessions on Claude: coming up with ideas, gathering data, analyzing data, and writing.

    Within each one, AI does some things and the scientist still does others. The work passes back and forth.

    How scientists collaborate with AI across four types of work

    Who does what in each kind of work

    4% of research sessions on Claude.

    1. You: Notice a gap or a surprising result
    2. AI: Suggests possible explanations
    3. You: Drop the weak ones and add what only you know
    4. AI: Argues against your favorite
    5. You: Choose the question worth pursuing

    The percentages are each use’s share of research sessions on Claude, from the report. The turns are examples, not data from the report.

    Try it in Claude

    1. Open claude.ai and start a new chat. Ask Claude to show you the same four uses in your own field.

    My field is [your field]. I am thinking about using AI for four types of work: coming up with ideas, gathering data, analyzing data, and writing.

    For each one, pick a real task from my field. Here in this chat, make me a simple but granular diagram of the workflow. Suggest who does each step: me, or the AI, and label the step with what is getting done.

    1. Look at who does what. Find one turn that Claude gave to AI that you would keep for yourself, and one turn it gave to you that you would be happy to hand over. There is no right answer.

    Key takeaway

    Scientists use AI for a few kinds of work: ideas, data gathering, analysis and writing. In each one, AI does some of the work and you still do some. You decide which is which.

    Done

Give AI the context and goals it needs

AIs tend to give generic answers unless they have context about your work. This section shows you what an AI needs to know to be helpful, and how to make that context persist between sessions. By the end of this section you will have an AI that already knows your research, your methods and your goals, plus five experiments to try with it.

Build good habits for working with AI

How you work with an AI affects the result as much as what you ask for. These habits apply to any task and any AI tool, and they keep you in control of your work and your decisions. By the end of this section you will have seven habits that get you better results from any AI tool, while the thinking and the decisions stay yours.

Learn to work agentically

In a chat, you direct every step, so the AI saves you time only while you are there. This section shows you how to hand over a whole workflow, and how to know whether you can trust the result. By the end of this section you will have a tested skill that does part of your work the way you would, and an agent that reports on your field every week.

Find the edge of Claude's evolving capabilities

AI capabilities are advancing rapidly. To be truly AI literate, you'll need to stay adaptive, keep an experimental mindset, and learn to think bigger about what's possible. By the end of this section you will have a first-hand sense of how far AI can go today, and a more ambitious version of one of your own ideas.

Set benchmarks for the progress that matters to you

New models come out often, and their public scores say little about your own work. This section gives you a repeatable way to measure whether AI is getting better at the tasks you care about, and to decide in advance what you will do when it is. By the end of this section you will have your own benchmark, so when a new model comes out you can tell in minutes whether it is better at your work.