Loading

AI Fluency for Scientists (beta)

A structured program that teaches you how to approach your work in an AI-fluent way.

40 lessons3 hrNo completion badge
What you’ll learnBy the end of this course, you’ll be able to
  • Get help analyzing sensitive data without sharing the data
  • Ask for answers you can check, with the code, assumptions and sources shown
  • Hand off a whole workflow, and test whether you can trust the result

Each lesson takes 2 to 7 minutes, and most of them are hands-on exercises in Claude.

What you will build

  • A workspace where Claude already knows your research, so you stop explaining it
  • An agent that finds the new papers in your field and reports to you every week
  • A five-task benchmark that shows whether a new model is better at your work

Who this course is for

Working scientists in the life sciences: bench, computational or clinical. No AI experience needed.

Lay the groundwork

Before you give an AI your work, develop a plan for how you will collaborate with it and what data you feel comfortable sharing with it. By the end of this section you will have an understanding of different approaches for collaborating with AI, and rules for what you want to share.

Give AI the context and goals it needs

AIs tend to give generic answers unless they have context about your work. This section shows you what an AI needs to know to be helpful, and how to make that context persist between sessions. By the end of this section you will have an AI that already knows your research, your methods and your goals, plus five experiments to try with it.

  • 8

    Set a clear goal for you and for the AI

    5 min

    Clearly communicating your goal, and your goal for the AI, will help ensure you get the kind of help you are looking for.

    Try it in Claude

    How you frame your goal changes how the AI approaches the problem. Ask the same question with three different goals, and compare the answers you receive.

    1. Open claude.ai in three browser tabs. Paste each of the below prompts into a different chat.

    Tab 1:

    I'm a [your role] and my work focuses on [your research area]. My goal is to learn more about how AI works. Your goal is to make me a step-by-step plan.

    Tab 2:

    I'm a [your role] and my work focuses on [your research area]. My goal is to accelerate my work using AI. Your goal is to make me a step-by-step plan.

    Tab 3:

    I'm a [your role] and my work focuses on [your research area]. My goal is to improve the quality of my work using AI. Your goal is to make me a step-by-step plan.

    1. In Tab 3, change Claude’s goal. You can refine your goal over the course of conversation as you develop your point of view on what will be most helpful. Paste the below prompt into Tab 3. Your own goal stays the same, while your goal for what you want from Claude changes.

    Paste this into Tab 3:

    Actually, your goal is to give me a list of five experiments I can try to use AI to improve the quality of my work, with a clear hypothesis for each.

    Base them on what I want from AI: [what you want AI to help with, and what you will keep]

    1. Rename the Tab 3 conversation AI Fluency course chat. You will use this chat for most of the course. Claude reads the whole chat each time, so it will keep track of your work and your five experiments. If the chat gets very long, Claude works from a summary of the earlier parts. Pin it in your Claude sidebar so it’s easy to find. If you’re not sure how to do that, ask Claude.

    Key takeaway

    If you feel like you are going around in circles with AI, take some time to reflect on your goals. Make sure they are the right ones.

    Done

Build good habits for working with AI

How you work with an AI affects the result as much as what you ask for. These habits apply to any task and any AI tool, and they keep you in control of your work and your decisions. By the end of this section you will have seven habits that get you better results from any AI tool, while the thinking and the decisions stay yours.

Learn to work agentically

In a chat, you direct every step, so the AI saves you time only while you are there. This section shows you how to hand over a whole workflow, and how to know whether you can trust the result. By the end of this section you will have a tested skill that does part of your work the way you would, and an agent that reports on your field every week.

Find the edge of Claude's evolving capabilities

AI capabilities are advancing rapidly. To be truly AI literate, you'll need to stay adaptive, keep an experimental mindset, and learn to think bigger about what's possible. By the end of this section you will have a first-hand sense of how far AI can go today, and a more ambitious version of one of your own ideas.

Set benchmarks for the progress that matters to you

New models come out often, and their public scores say little about your own work. This section gives you a repeatable way to measure whether AI is getting better at the tasks you care about, and to decide in advance what you will do when it is. By the end of this section you will have your own benchmark, so when a new model comes out you can tell in minutes whether it is better at your work.