Loading

AI Fluency for Scientists (beta)

A structured program that teaches you how to approach your work in an AI-fluent way.

40 lessons3 hrNo completion badge
What you’ll learnBy the end of this course, you’ll be able to
  • Get help analyzing sensitive data without sharing the data
  • Ask for answers you can check, with the code, assumptions and sources shown
  • Hand off a whole workflow, and test whether you can trust the result

Each lesson takes 2 to 7 minutes, and most of them are hands-on exercises in Claude.

What you will build

  • A workspace where Claude already knows your research, so you stop explaining it
  • An agent that finds the new papers in your field and reports to you every week
  • A five-task benchmark that shows whether a new model is better at your work

Who this course is for

Working scientists in the life sciences: bench, computational or clinical. No AI experience needed.

Lay the groundwork

Before you give an AI your work, develop a plan for how you will collaborate with it and what data you feel comfortable sharing with it. By the end of this section you will have an understanding of different approaches for collaborating with AI, and rules for what you want to share.

  • 1

    Set a daily reminder

    2 min

    Each module in this course takes 2 to 7 minutes. If you do one every weekday, you will finish in about eight weeks.

    The hard part is remembering to come back. In this exercise you will set a reminder, so you don’t have to.

    Set it up

    1. Pick a time that you can keep. Choose 10 minutes that are usually quiet, such as with your first coffee or during an incubation.

    2. Choose how you want to be reminded. For the options with a prompt, open claude.ai, start a new chat and paste it in.

    Pick one

    Sends you a nudge each weekday.

    Set up a scheduled task that runs every weekday at [a time of day] for the next eight weeks.

    Each time, remind me to do the next module of my course, AI Fluency for Scientists. Give me one short line of encouragement and this link: academy.claude.com/courses/ai-fluency-for-scientists

    Send it by email if you can. If you can't, tell me where I will see it.

    1. Check that it is set. Find the first reminder in your calendar, or under Scheduled in Claude’s sidebar. If you miss a day, pick up where you left off.

    Key takeaway

    One short module a day adds up. Set the reminder once, and let it bring you back.

    Done

Give AI the context and goals it needs

AIs tend to give generic answers unless they have context about your work. This section shows you what an AI needs to know to be helpful, and how to make that context persist between sessions. By the end of this section you will have an AI that already knows your research, your methods and your goals, plus five experiments to try with it.

Build good habits for working with AI

How you work with an AI affects the result as much as what you ask for. These habits apply to any task and any AI tool, and they keep you in control of your work and your decisions. By the end of this section you will have seven habits that get you better results from any AI tool, while the thinking and the decisions stay yours.

Learn to work agentically

In a chat, you direct every step, so the AI saves you time only while you are there. This section shows you how to hand over a whole workflow, and how to know whether you can trust the result. By the end of this section you will have a tested skill that does part of your work the way you would, and an agent that reports on your field every week.

Find the edge of Claude's evolving capabilities

AI capabilities are advancing rapidly. To be truly AI literate, you'll need to stay adaptive, keep an experimental mindset, and learn to think bigger about what's possible. By the end of this section you will have a first-hand sense of how far AI can go today, and a more ambitious version of one of your own ideas.

Set benchmarks for the progress that matters to you

New models come out often, and their public scores say little about your own work. This section gives you a repeatable way to measure whether AI is getting better at the tasks you care about, and to decide in advance what you will do when it is. By the end of this section you will have your own benchmark, so when a new model comes out you can tell in minutes whether it is better at your work.