Loading

AI Fluency for Scientists (beta)

A structured program that teaches you how to approach your work in an AI-fluent way.

40 lessons3 hrNo completion badge
What you’ll learnBy the end of this course, you’ll be able to
  • Get help analyzing sensitive data without sharing the data
  • Ask for answers you can check, with the code, assumptions and sources shown
  • Hand off a whole workflow, and test whether you can trust the result

Each lesson takes 2 to 7 minutes, and most of them are hands-on exercises in Claude.

What you will build

  • A workspace where Claude already knows your research, so you stop explaining it
  • An agent that finds the new papers in your field and reports to you every week
  • A five-task benchmark that shows whether a new model is better at your work

Who this course is for

Working scientists in the life sciences: bench, computational or clinical. No AI experience needed.

Lay the groundwork

Before you give an AI your work, develop a plan for how you will collaborate with it and what data you feel comfortable sharing with it. By the end of this section you will have an understanding of different approaches for collaborating with AI, and rules for what you want to share.

Give AI the context and goals it needs

AIs tend to give generic answers unless they have context about your work. This section shows you what an AI needs to know to be helpful, and how to make that context persist between sessions. By the end of this section you will have an AI that already knows your research, your methods and your goals, plus five experiments to try with it.

Build good habits for working with AI

How you work with an AI affects the result as much as what you ask for. These habits apply to any task and any AI tool, and they keep you in control of your work and your decisions. By the end of this section you will have seven habits that get you better results from any AI tool, while the thinking and the decisions stay yours.

Learn to work agentically

In a chat, you direct every step, so the AI saves you time only while you are there. This section shows you how to hand over a whole workflow, and how to know whether you can trust the result. By the end of this section you will have a tested skill that does part of your work the way you would, and an agent that reports on your field every week.

  • 26

    Test your skill and make one improvement

    5 min

    A skill is rarely right the first time. To improve it, run it, judge the output yourself, and show Claude what better looks like. A skill is a set of written instructions that Claude opens when a job matches it.

    In this exercise you will run your skill, improve the output yourself, and ask Claude to change the skill’s instructions so that it does better next time.

    Try it in Claude

    1. Start a new chat, so that Claude has only the skill to go on. Before you send your first message, turn memory off for this chat only, if it’s on. See how in the Help Center. Run your skill on a made-up example, or on something of your own.

    Pick one

    Nothing to share.

    Make up a realistic input for my [name of your skill] skill and show it to me. Then use the skill on it.

    1. Improve the output yourself. Copy it into a document and edit it until it is the version you wanted. If it is already that good, run the skill on something harder.

    2. Give your version back to Claude, and ask what it would change in the skill.

    In the same chat:

    This is a better version of it:

    [your improved version]

    What would you change about the instructions in the skill in order to do this more reliably?

    1. Ask Claude to make the changes, then read the instructions again. Tell Claude about anything you would still make better. If Claude can’t change the skill itself, ask it for a step-by-step guide.

    In the same chat:

    Make those changes to the skill. Then show me the instructions.

    Key takeaway

    To improve a skill, run it, improve the output yourself, and show Claude your better version. Then ask what it would change in the instructions.

    Done

Find the edge of Claude's evolving capabilities

AI capabilities are advancing rapidly. To be truly AI literate, you'll need to stay adaptive, keep an experimental mindset, and learn to think bigger about what's possible. By the end of this section you will have a first-hand sense of how far AI can go today, and a more ambitious version of one of your own ideas.

Set benchmarks for the progress that matters to you

New models come out often, and their public scores say little about your own work. This section gives you a repeatable way to measure whether AI is getting better at the tasks you care about, and to decide in advance what you will do when it is. By the end of this section you will have your own benchmark, so when a new model comes out you can tell in minutes whether it is better at your work.