Loading

AI Fluency for Scientists (beta)

A structured program that teaches you how to approach your work in an AI-fluent way.

40 lessons3 hrNo completion badge
What you’ll learnBy the end of this course, you’ll be able to
  • Get help analyzing sensitive data without sharing the data
  • Ask for answers you can check, with the code, assumptions and sources shown
  • Hand off a whole workflow, and test whether you can trust the result

Each lesson takes 2 to 7 minutes, and most of them are hands-on exercises in Claude.

What you will build

  • A workspace where Claude already knows your research, so you stop explaining it
  • An agent that finds the new papers in your field and reports to you every week
  • A five-task benchmark that shows whether a new model is better at your work

Who this course is for

Working scientists in the life sciences: bench, computational or clinical. No AI experience needed.

Lay the groundwork

Before you give an AI your work, develop a plan for how you will collaborate with it and what data you feel comfortable sharing with it. By the end of this section you will have an understanding of different approaches for collaborating with AI, and rules for what you want to share.

Give AI the context and goals it needs

AIs tend to give generic answers unless they have context about your work. This section shows you what an AI needs to know to be helpful, and how to make that context persist between sessions. By the end of this section you will have an AI that already knows your research, your methods and your goals, plus five experiments to try with it.

Build good habits for working with AI

How you work with an AI affects the result as much as what you ask for. These habits apply to any task and any AI tool, and they keep you in control of your work and your decisions. By the end of this section you will have seven habits that get you better results from any AI tool, while the thinking and the decisions stay yours.

Learn to work agentically

In a chat, you direct every step, so the AI saves you time only while you are there. This section shows you how to hand over a whole workflow, and how to know whether you can trust the result. By the end of this section you will have a tested skill that does part of your work the way you would, and an agent that reports on your field every week.

Find the edge of Claude's evolving capabilities

AI capabilities are advancing rapidly. To be truly AI literate, you'll need to stay adaptive, keep an experimental mindset, and learn to think bigger about what's possible. By the end of this section you will have a first-hand sense of how far AI can go today, and a more ambitious version of one of your own ideas.

  • 32

    Think more ambitiously: level up your ideas

    2 min

    You can use AI to make an idea more ambitious, not only to carry it out faster.

    In this exercise you will ask Claude to take one of your experiments and show you three ways to think more ambitiously about it. Then you will give Claude your feedback on its ideas, as you would to a colleague.

    Try it in Claude

    1. Go to your course chat.

    Pick one of my experiments from my folder and walk me through how I can think more ambitiously here.

    Give me three versions, each ambitious in a different way:
    - Altitude: what outcome is this really for, and what would going after that outcome directly look like?
    - Depth: what would the most thorough version look like, done as the best person in the world would do it?
    - Range: which other fields' methods would change what's possible here?

    1. Read Claude’s response. Imagine that someone you work with suggested these ideas to you. What feedback would you give them? What would you push back on? What do you like? Give that feedback to Claude, then see what it says.

    Key takeaway

    When AI makes the work faster, doing the same project sooner is only one option. Ask also for a version that goes after the larger outcome (altitude), one that does the work more thoroughly (depth), and one that borrows methods from other fields (range).

    Done

Set benchmarks for the progress that matters to you

New models come out often, and their public scores say little about your own work. This section gives you a repeatable way to measure whether AI is getting better at the tasks you care about, and to decide in advance what you will do when it is. By the end of this section you will have your own benchmark, so when a new model comes out you can tell in minutes whether it is better at your work.