Loading

AI Fluency for Scientists (beta)

A structured program that teaches you how to approach your work in an AI-fluent way.

40 lessons3 hrNo completion badge
What you’ll learnBy the end of this course, you’ll be able to
  • Get help analyzing sensitive data without sharing the data
  • Ask for answers you can check, with the code, assumptions and sources shown
  • Hand off a whole workflow, and test whether you can trust the result

Each lesson takes 2 to 7 minutes, and most of them are hands-on exercises in Claude.

What you will build

  • A workspace where Claude already knows your research, so you stop explaining it
  • An agent that finds the new papers in your field and reports to you every week
  • A five-task benchmark that shows whether a new model is better at your work

Who this course is for

Working scientists in the life sciences: bench, computational or clinical. No AI experience needed.

Lay the groundwork

Before you give an AI your work, develop a plan for how you will collaborate with it and what data you feel comfortable sharing with it. By the end of this section you will have an understanding of different approaches for collaborating with AI, and rules for what you want to share.

Give AI the context and goals it needs

AIs tend to give generic answers unless they have context about your work. This section shows you what an AI needs to know to be helpful, and how to make that context persist between sessions. By the end of this section you will have an AI that already knows your research, your methods and your goals, plus five experiments to try with it.

Build good habits for working with AI

How you work with an AI affects the result as much as what you ask for. These habits apply to any task and any AI tool, and they keep you in control of your work and your decisions. By the end of this section you will have seven habits that get you better results from any AI tool, while the thinking and the decisions stay yours.

  • 15

    Treat the first output as a draft

    5 min

    Iteration is a key AI fluency skill. Assume the first output an AI gives you is a draft. You can give it feedback to make it better, as you would with a colleague.

    In this exercise you will give Claude feedback on your list of five experiments in three ways: vague feedback, specific feedback, and feedback from the perspective of an expert in another field.

    Try it in Claude

    1. Go to your course chat. We are going to iterate on the five experiments in your experiments file. First, we are going to give Claude vague feedback to see how it responds.

    Show me the five experiments in my experiments file. Then tell me how you would improve these experiments.

    1. Read through Claude's suggestions. The recommended improvements are probably fine, but generic. Remember, these are statistically the most likely improvements, which does not make them the best.

    Think on your own

    Ask yourself: Which of the five experiments is the weakest, and what is wrong with it? How would you make it better? Would you improve the specific experiment, or come up with an entirely different one?

    1. Now give Claude that specific feedback.

    In the same chat:

    I have feedback on these experiments. The weakest experiment is this: [the weakest experiment, and what's wrong with it]

    Based on this feedback, give me some recommended improvements to all the experiments.

    1. Notice that Claude improved several experiments, not only the one you gave feedback on. It probably tried to generalize your feedback so it could apply it to other experiments, too.

    2. Extend the feedback beyond your own expertise. You can guide an AI to improve its own work by having it assess that work through different lenses. Here, you will ask it to approach the feedback from the perspective of an expert in behavior change.

    In the same chat:

    If you were a world-class expert in behavior change, focused on helping scientists change how they work by using AI, what recommendations would you give me that would help make these experiments more effective? Remember, my goal is to transform how I work to take advantage of the power of AI.

    1. Now we will synthesize the conversation and update the experiments. Start by asking Claude to show you the changes so you can decide if you agree.

    In the same chat, paste:

    Let's actually change these experiments based on the most useful insights from this conversation. Recommend specific changes to the experiments based on that approach. Show me a table: the old experiment, the new experiment, and why you would change it.

    Then, tell Claude to update the file:

    I agree with your changes. Go ahead and update the file.

    Key takeaway

    Assume the first output is a draft. The more specific your feedback, the better the next draft. You can also ask the AI to assess its work from the perspective of an expert in a field you don’t know, and then decide which of its recommendations to keep.

    Done

Learn to work agentically

In a chat, you direct every step, so the AI saves you time only while you are there. This section shows you how to hand over a whole workflow, and how to know whether you can trust the result. By the end of this section you will have a tested skill that does part of your work the way you would, and an agent that reports on your field every week.

Find the edge of Claude's evolving capabilities

AI capabilities are advancing rapidly. To be truly AI literate, you'll need to stay adaptive, keep an experimental mindset, and learn to think bigger about what's possible. By the end of this section you will have a first-hand sense of how far AI can go today, and a more ambitious version of one of your own ideas.

Set benchmarks for the progress that matters to you

New models come out often, and their public scores say little about your own work. This section gives you a repeatable way to measure whether AI is getting better at the tasks you care about, and to decide in advance what you will do when it is. By the end of this section you will have your own benchmark, so when a new model comes out you can tell in minutes whether it is better at your work.