Loading

AI Fluency for Scientists (beta)

A structured program that teaches you how to approach your work in an AI-fluent way.

40 lessons3 hrNo completion badge
What you’ll learnBy the end of this course, you’ll be able to
  • Get help analyzing sensitive data without sharing the data
  • Ask for answers you can check, with the code, assumptions and sources shown
  • Hand off a whole workflow, and test whether you can trust the result

Each lesson takes 2 to 7 minutes, and most of them are hands-on exercises in Claude.

What you will build

  • A workspace where Claude already knows your research, so you stop explaining it
  • An agent that finds the new papers in your field and reports to you every week
  • A five-task benchmark that shows whether a new model is better at your work

Who this course is for

Working scientists in the life sciences: bench, computational or clinical. No AI experience needed.

Lay the groundwork

Before you give an AI your work, develop a plan for how you will collaborate with it and what data you feel comfortable sharing with it. By the end of this section you will have an understanding of different approaches for collaborating with AI, and rules for what you want to share.

Give AI the context and goals it needs

AIs tend to give generic answers unless they have context about your work. This section shows you what an AI needs to know to be helpful, and how to make that context persist between sessions. By the end of this section you will have an AI that already knows your research, your methods and your goals, plus five experiments to try with it.

Build good habits for working with AI

How you work with an AI affects the result as much as what you ask for. These habits apply to any task and any AI tool, and they keep you in control of your work and your decisions. By the end of this section you will have seven habits that get you better results from any AI tool, while the thinking and the decisions stay yours.

  • 18

    Try speaking out loud

    5 min

    You can speak to an AI instead of typing. Speaking is good for when you want to get thoughts out of your head as quickly as possible, or when you want to process your thinking out loud, like you might with a colleague.

    In this exercise you will talk through a problem in your work for two minutes, then see what Claude does with what you said.

    Try it in Claude

    1. Think of a problem you have had in your work recently, or something you have been struggling with. Pick one that your sharing rules allow you to discuss. Don’t plan what you will say about it.

    2. Go to your course chat and click the microphone button. What you say is turned into text in the message box. If you can’t find the button, ask Claude how to turn on dictation.

    3. Start by saying this out loud.

    Say this:

    I want to talk through a problem I've been having. Play back what you're hearing, and give me a suggestion for the best way to move forward.

    1. Set a timer for two minutes and keep talking until it goes off. Don’t tidy your thoughts up first. Say whatever comes to mind, such as why the problem matters, what you have tried, and what worries you.

    2. Press Enter and read what Claude says.

    Key takeaway

    When a problem is tangled, talk it through out loud and ask the AI to play back what it heard. Speech is messier than typing, so check what it did with what you said.

    Done

Learn to work agentically

In a chat, you direct every step, so the AI saves you time only while you are there. This section shows you how to hand over a whole workflow, and how to know whether you can trust the result. By the end of this section you will have a tested skill that does part of your work the way you would, and an agent that reports on your field every week.

Find the edge of Claude's evolving capabilities

AI capabilities are advancing rapidly. To be truly AI literate, you'll need to stay adaptive, keep an experimental mindset, and learn to think bigger about what's possible. By the end of this section you will have a first-hand sense of how far AI can go today, and a more ambitious version of one of your own ideas.

Set benchmarks for the progress that matters to you

New models come out often, and their public scores say little about your own work. This section gives you a repeatable way to measure whether AI is getting better at the tasks you care about, and to decide in advance what you will do when it is. By the end of this section you will have your own benchmark, so when a new model comes out you can tell in minutes whether it is better at your work.