Loading

AI Fluency for Scientists (beta)

A structured program that teaches you how to approach your work in an AI-fluent way.

40 lessons3 hrNo completion badge
What you’ll learnBy the end of this course, you’ll be able to
  • Get help analyzing sensitive data without sharing the data
  • Ask for answers you can check, with the code, assumptions and sources shown
  • Hand off a whole workflow, and test whether you can trust the result

Each lesson takes 2 to 7 minutes, and most of them are hands-on exercises in Claude.

What you will build

  • A workspace where Claude already knows your research, so you stop explaining it
  • An agent that finds the new papers in your field and reports to you every week
  • A five-task benchmark that shows whether a new model is better at your work

Who this course is for

Working scientists in the life sciences: bench, computational or clinical. No AI experience needed.

Lay the groundwork

Before you give an AI your work, develop a plan for how you will collaborate with it and what data you feel comfortable sharing with it. By the end of this section you will have an understanding of different approaches for collaborating with AI, and rules for what you want to share.

Give AI the context and goals it needs

AIs tend to give generic answers unless they have context about your work. This section shows you what an AI needs to know to be helpful, and how to make that context persist between sessions. By the end of this section you will have an AI that already knows your research, your methods and your goals, plus five experiments to try with it.

Build good habits for working with AI

How you work with an AI affects the result as much as what you ask for. These habits apply to any task and any AI tool, and they keep you in control of your work and your decisions. By the end of this section you will have seven habits that get you better results from any AI tool, while the thinking and the decisions stay yours.

  • 19

    Use AI to model decisions, not to decide

    5 min

    When you face a choice, use AI to model the decision, not to make it. A decision model is a table that lists the criteria for the choice, how much each criterion counts (its weight), and a score for every option. This allows you to put the AI to work while staying in control of decisions.

    In this exercise you will work on a real decision that you face now. You will ask Claude to build a decision model, then ask it for a briefing that helps you make the decision.

    Try it in Claude

    1. Think of a decision you face in your work, with two to four options. For example: which instrument to buy, which method to use, or which journal to submit to. Pick one that your sharing rules allow you to discuss.

    2. Go to your course chat and ask Claude to build a decision model. You should get a table with a row for each option, a column for each criterion, a total score, and a recommendation.

    I need to decide [a decision you face in your work, and the options].

    Build a decision model for this choice. Use your own judgment to pick the criteria and give each one a weight. Score every option, show me the table, and recommend one.

    1. Ask Claude for a briefing to help you make the decision. A decision model rests on assumptions. The briefing should tell you what they are and what would make them wrong.

    In the same chat:

    Prepare a short briefing to help me make this decision. Include the assumptions your model relies on, and the circumstances that, if true, would undermine those assumptions.

    1. Make the decision. The model and the briefing inform that choice, but the choice is yours.

    Key takeaway

    Use AI to model a decision, not to make it. Ask for the criteria, the weights and the scores behind any recommendation, and for the circumstances that would undermine it. Then decide for yourself.

    Done

Learn to work agentically

In a chat, you direct every step, so the AI saves you time only while you are there. This section shows you how to hand over a whole workflow, and how to know whether you can trust the result. By the end of this section you will have a tested skill that does part of your work the way you would, and an agent that reports on your field every week.

Find the edge of Claude's evolving capabilities

AI capabilities are advancing rapidly. To be truly AI literate, you'll need to stay adaptive, keep an experimental mindset, and learn to think bigger about what's possible. By the end of this section you will have a first-hand sense of how far AI can go today, and a more ambitious version of one of your own ideas.

Set benchmarks for the progress that matters to you

New models come out often, and their public scores say little about your own work. This section gives you a repeatable way to measure whether AI is getting better at the tasks you care about, and to decide in advance what you will do when it is. By the end of this section you will have your own benchmark, so when a new model comes out you can tell in minutes whether it is better at your work.