Loading

AI Fluency for Scientists (beta)

A structured program that teaches you how to approach your work in an AI-fluent way.

40 lessons3 hrNo completion badge
What you’ll learnBy the end of this course, you’ll be able to
  • Get help analyzing sensitive data without sharing the data
  • Ask for answers you can check, with the code, assumptions and sources shown
  • Hand off a whole workflow, and test whether you can trust the result

Each lesson takes 2 to 7 minutes, and most of them are hands-on exercises in Claude.

What you will build

  • A workspace where Claude already knows your research, so you stop explaining it
  • An agent that finds the new papers in your field and reports to you every week
  • A five-task benchmark that shows whether a new model is better at your work

Who this course is for

Working scientists in the life sciences: bench, computational or clinical. No AI experience needed.

Lay the groundwork

Before you give an AI your work, develop a plan for how you will collaborate with it and what data you feel comfortable sharing with it. By the end of this section you will have an understanding of different approaches for collaborating with AI, and rules for what you want to share.

Give AI the context and goals it needs

AIs tend to give generic answers unless they have context about your work. This section shows you what an AI needs to know to be helpful, and how to make that context persist between sessions. By the end of this section you will have an AI that already knows your research, your methods and your goals, plus five experiments to try with it.

Build good habits for working with AI

How you work with an AI affects the result as much as what you ask for. These habits apply to any task and any AI tool, and they keep you in control of your work and your decisions. By the end of this section you will have seven habits that get you better results from any AI tool, while the thinking and the decisions stay yours.

Learn to work agentically

In a chat, you direct every step, so the AI saves you time only while you are there. This section shows you how to hand over a whole workflow, and how to know whether you can trust the result. By the end of this section you will have a tested skill that does part of your work the way you would, and an agent that reports on your field every week.

  • 27

    Write an eval for your skill

    5 min

    An eval is a reusable way to tell whether your skill did a good job. It names the attributes of a good output, and says what passing looks like for each one. You know what good looks like in your work, so write the first version yourself.

    In this exercise you will write an eval for your skill, ask Claude to help you improve it, and use it to grade a result.

    Try it in Claude

    A real eval

    This eval is for an AI that reviews clinical trial documents and flags possible errors. Each error it flagged was graded against seven criteria. Here are three of them.

    What it checksPasses when
    Is the error real?The document’s own text proves the error. For example, two sections give different sample sizes.
    Does it affect the results?Correcting it would change the trial’s rule for declaring success, its stated statistical power, or the width of its confidence intervals.
    Is it a mistake, not a choice?It looks like an oversight. If the document explains the choice, or a careful author could reasonably have made it on purpose, it fails.

    Write your eval

    Write three attributes of a good output from your skill. After each one, write a line that says what passing looks like.

    1. Go to your course chat. Ask Claude to help you improve what you wrote.

    Here is an eval I wrote for my [name of your skill] skill:

    [your eval]

    How would you improve it? Point out any line that two people could grade differently, and anything important I left out. Suggest changes, but don't rewrite it for me.

    1. Decide which suggestions to take. Edit your eval in the box above. Claude’s suggestions are advice, and you decide what counts as good.

    2. Start a new chat, so that Claude has only the skill to go on. Before you send your first message, turn memory off for this chat only, if it’s on. See how in the Help Center. Run the skill.

    In the new chat:

    Make up a realistic input for my [name of your skill] skill and show it to me. Then use the skill on it.

    1. Grade the result yourself, then ask Claude to grade it. Where the two of you disagree, the line is too vague, so rewrite it.

    In the same chat:

    Grade that result against this eval:

    [your eval]

    Give me pass or fail for each line, with the evidence.

    1. Save the eval with the skill.

    In the same chat:

    Add the final eval to the end of my [name of your skill] skill, under the heading “How to check the result.” Then show me the instructions.

    Key takeaway

    An eval is a reusable way to tell whether a result is good. Write it yourself first, because you know what good looks like. Then use AI to make it sharper.

    Done

Find the edge of Claude's evolving capabilities

AI capabilities are advancing rapidly. To be truly AI literate, you'll need to stay adaptive, keep an experimental mindset, and learn to think bigger about what's possible. By the end of this section you will have a first-hand sense of how far AI can go today, and a more ambitious version of one of your own ideas.

Set benchmarks for the progress that matters to you

New models come out often, and their public scores say little about your own work. This section gives you a repeatable way to measure whether AI is getting better at the tasks you care about, and to decide in advance what you will do when it is. By the end of this section you will have your own benchmark, so when a new model comes out you can tell in minutes whether it is better at your work.