Loading

AI Fluency for Scientists (beta)

A structured program that teaches you how to approach your work in an AI-fluent way.

40 lessons3 hrNo completion badge
What you’ll learnBy the end of this course, you’ll be able to
  • Get help analyzing sensitive data without sharing the data
  • Ask for answers you can check, with the code, assumptions and sources shown
  • Hand off a whole workflow, and test whether you can trust the result

Each lesson takes 2 to 7 minutes, and most of them are hands-on exercises in Claude.

What you will build

  • A workspace where Claude already knows your research, so you stop explaining it
  • An agent that finds the new papers in your field and reports to you every week
  • A five-task benchmark that shows whether a new model is better at your work

Who this course is for

Working scientists in the life sciences: bench, computational or clinical. No AI experience needed.

Lay the groundwork

Before you give an AI your work, develop a plan for how you will collaborate with it and what data you feel comfortable sharing with it. By the end of this section you will have an understanding of different approaches for collaborating with AI, and rules for what you want to share.

Give AI the context and goals it needs

AIs tend to give generic answers unless they have context about your work. This section shows you what an AI needs to know to be helpful, and how to make that context persist between sessions. By the end of this section you will have an AI that already knows your research, your methods and your goals, plus five experiments to try with it.

Build good habits for working with AI

How you work with an AI affects the result as much as what you ask for. These habits apply to any task and any AI tool, and they keep you in control of your work and your decisions. By the end of this section you will have seven habits that get you better results from any AI tool, while the thinking and the decisions stay yours.

  • 20

    Write with AI, and stay accountable for what you send

    7 min

    AI can help you communicate, but you are still responsible for anything you send. You should not expect someone to put more time into reading something than you put into writing it.

    To write well with AI, you need to be involved at every stage. In this exercise you will start a one-page memo about what will look most different about your work a year from now, and how you will experiment your way there. You will work through it with Claude in stages: first the structure, then the thesis, then one paragraph at a time. You will give feedback at each stage.

    Try it in Claude

    Three rules for writing with AI:

    • You are accountable. Your name is on the message, so every claim in it is yours to defend.
    • Read everything before you send it. That includes anything Claude drafted, shortened or rephrased.
    • Work in pieces and in rounds. Start with the structure, then work on each piece, then on the whole thing. Give feedback every time.

    First, choose your reader

    Who should read your memo? Choose one of these, or write your own.

    1. Go to your course chat. Start with the structure, not with a draft.

    I want to write a one-page memo for [your reader]. It should say what will look most different about my work a year from now, and how I will experiment my way there. Build on what you know about my work from this conversation.

    Don't draft it. First ask me up to three questions about what I want to say, one at a time. Then propose two different structures, each as a short outline, and tell me what each one emphasizes.

    1. Answer Claude’s questions. This is easier if you speak your answers instead of typing them. You should then get two outlines. Pick the one that fits what you want to say, and tell Claude what you would change in it.

    2. Ask Claude for a thesis statement. This is the one point the memo has to make. Tell Claude what you agree with and what you disagree with, until it says what you mean.

    In the same chat:

    Propose a thesis statement for the memo, in one or two sentences. Don't draft anything else yet.

    1. Practice finding the right balance between your own thinking and how you want to pull in the AI to help. For example, you can start by writing the introduction yourself, then asking AI to edit. Write the first paragraph of your paper, and then share it with Claude and say:

    In the same chat:

    Edit this for clarity.

    1. Now, write the next paragraph. Ask Claude to find ways to make your writing better. Share the new paragraph with Claude, and ask:

    In the same chat:

    I want this paragraph to be the best that it can possibly be. What are three things I may not be considering that would help me get there?

    1. We'll stop here for this exercise. If you'd like to finish your memo, keep going one paragraph at a time.

    Key takeaway

    To write well with AI, stay involved at every stage: first the structure, then each piece, then the whole thing. Remember, you remain accountable for what you send.

    Done

Learn to work agentically

In a chat, you direct every step, so the AI saves you time only while you are there. This section shows you how to hand over a whole workflow, and how to know whether you can trust the result. By the end of this section you will have a tested skill that does part of your work the way you would, and an agent that reports on your field every week.

Find the edge of Claude's evolving capabilities

AI capabilities are advancing rapidly. To be truly AI literate, you'll need to stay adaptive, keep an experimental mindset, and learn to think bigger about what's possible. By the end of this section you will have a first-hand sense of how far AI can go today, and a more ambitious version of one of your own ideas.

Set benchmarks for the progress that matters to you

New models come out often, and their public scores say little about your own work. This section gives you a repeatable way to measure whether AI is getting better at the tasks you care about, and to decide in advance what you will do when it is. By the end of this section you will have your own benchmark, so when a new model comes out you can tell in minutes whether it is better at your work.